---
title: Claude Platform OAuth
url: https://platform.claude.com/docs/en/manage-claude/oauth-apps/overview
description: Let your users sign in or pay for usage with their Claude account.
---

<Warning>
  Claude Platform OAuth is a Beta Service: prerelease software provided under your agreement with Anthropic, such as the [Commercial Terms of Service](https://www.anthropic.com/legal/commercial-terms), and the [Service Specific Terms](https://www.anthropic.com/legal/service-specific-terms). Endpoints, parameters, and behavior can change during the beta. It might not be suitable for production use.
</Warning>

If your users already use Claude, you might want them to sign up without a new password or to pay for usage through their own organization. With Claude Platform OAuth, people use their Claude account to approve what your product asks for. It powers features such as these:

* [Signing in with Claude](https://platform.claude.com/docs/en/manage-claude/oauth-apps/sign-in-with-claude) lets your users sign up for and log in to your product with their Claude account.
* [Linked billing](https://platform.claude.com/docs/en/manage-claude/oauth-apps/linked-billing) lets your customers pay for the Claude usage in your product through their own Claude organization.

To call Claude for your own product with your organization’s credentials, you don’t need an OAuth app: see [Authentication](https://platform.claude.com/docs/en/manage-claude/authentication).

The rest of this page, up to [Choose your path](https://platform.claude.com/docs/en/manage-claude/oauth-apps/overview#choose-your-path), uses Linked billing to explain OAuth apps. For the sign-in flow, see [How signing in with Claude works](https://platform.claude.com/docs/en/manage-claude/oauth-apps/sign-in-with-claude#how-it-works).

To offer Linked billing, you need an OAuth app and an [identity provider](https://platform.claude.com/docs/en/manage-claude/oauth-apps/overview#no-client-secret) that issues tokens to your back end. Your customers need a Claude organization that pays Anthropic directly: see [Eligible customers](https://platform.claude.com/docs/en/manage-claude/oauth-apps/linked-billing#eligible-customers).

## How it works

A customer approves your app once. That creates a connection, which ties their Claude organization to your app until they or you end it.

A user at your customer’s company clicks the [Link your Claude organization button](https://platform.claude.com/docs/en/manage-claude/oauth-apps/buttons#linked-billing) in your product. Your back end sends them to Claude’s approval page on `auth.claude.com`. If they have the Admin or Billing role in the customer’s organization, they approve your app, and the browser comes back with a one-time code. Your back end exchanges the code for the connection’s ID and OAuth tokens. After that, Anthropic can bill the customer’s organization for requests that your back end makes for them.

<Frame>
  ![Sequence diagram: the person approves your app at auth.claude.com, then your back end exchanges the one-time code](https://platform.claude.com/docs/images/linked-billing-round-trip.svg)

  Three participants side by side: the customer's browser, your back end, and auth.claude.com, with time running down. The person clicks the link button, and the browser sends the click to your back end. Your back end redirects the browser to Claude's approval page. In the browser, the person signs in to auth.claude.com and approves your app. Then, auth.claude.com redirects the browser back with a one-time code, and the browser delivers the code to your back end. Your back end sends the code to auth.claude.com in the code exchange and gets back the connection ID and OAuth tokens.
</Frame>

Someone without either role can’t approve: see [What your customers see](https://platform.claude.com/docs/en/manage-claude/oauth-apps/linked-billing/what-your-customers-see#approving-the-link). If you know OAuth, this is the authorization code flow with PKCE.

### Your OAuth app

Your OAuth app is your product’s registration with Anthropic. An Admin of your Claude organization creates it in the Claude Console, and it gives your product a client ID. On the approval page, customers see its name, its logo, and what it asks for.

### An identity provider for your back end

Your back end can authenticate its requests to `auth.claude.com` with a token from your identity provider, through [Workload Identity Federation](https://platform.claude.com/docs/en/manage-claude/workload-identity-federation). Any OpenID Connect issuer works, and there are [guides for common identity providers](https://platform.claude.com/docs/en/manage-claude/workload-identity-federation#identity-providers).

## Choose your path

Start with the task you have now. To build a Linked billing integration, [set up your app](https://platform.claude.com/docs/en/manage-claude/oauth-apps/linked-billing/set-up-your-app), [link and bill a test customer](https://platform.claude.com/docs/en/manage-claude/oauth-apps/linked-billing/link-and-bill-a-customer), and then [test and publish your app](https://platform.claude.com/docs/en/manage-claude/oauth-apps/linked-billing/test-and-publish). Until your app is live, only its test users can link it, so first [add your test customer’s approver](https://platform.claude.com/docs/en/manage-claude/oauth-apps/linked-billing/test-and-publish#add-test-users).

To support signing in with Claude, [set up your app for sign-in](https://platform.claude.com/docs/en/manage-claude/oauth-apps/sign-in-with-claude-setup), and then let people [sign up from your connector](https://platform.claude.com/docs/en/manage-claude/oauth-apps/sign-in-from-your-connector) or [sign in from your product](https://platform.claude.com/docs/en/manage-claude/oauth-apps/sign-in-with-claude-flow). To open the app to any Claude user, [publish it for review](https://platform.claude.com/docs/en/manage-claude/oauth-apps/sign-in-with-claude-setup#publish-the-app).

<CardGroup cols={2}>
  <Card title="Linked billing" icon="coins" href="https://platform.claude.com/docs/en/manage-claude/oauth-apps/linked-billing">
    Decide whether Linked billing fits your product and your customers
  </Card>

  <Card title="Set up your app for Linked billing" icon="settings" href="https://platform.claude.com/docs/en/manage-claude/oauth-apps/linked-billing/set-up-your-app">
    Register your app, then go on to link and bill a customer
  </Card>

  <Card title="Manage linked customers" icon="list" href="https://platform.claude.com/docs/en/manage-claude/oauth-apps/linked-billing/manage-customers">
    Support a linked customer, check whether they’re still linked, or link them again
  </Card>

  <Card title="Linked billing errors" icon="triangle-alert" href="https://platform.claude.com/docs/en/manage-claude/oauth-apps/linked-billing/errors">
    Fix an error that linking or billing returns
  </Card>

  <Card title="What your customers see" icon="browser" href="https://platform.claude.com/docs/en/manage-claude/oauth-apps/linked-billing/what-your-customers-see">
    For product and support teams: the approval page, spend caps, and emails that your customers see
  </Card>

  <Card title="OAuth endpoints and parameters" icon="book" href="https://platform.claude.com/docs/en/manage-claude/oauth-apps/endpoints-and-parameters">
    Look up an exact endpoint, parameter, scope, OAuth token field, or error
  </Card>

  <Card title="Let people sign in with Claude" icon="fingerprint" href="https://platform.claude.com/docs/en/manage-claude/oauth-apps/sign-in-with-claude">
    Decide whether sign-in with a Claude account fits your product
  </Card>

  <Card title="Add Claude as a sign-in option for your connector" icon="link" href="https://claude.com/docs/connectors/building/sign-in-with-claude">
    For connector developers: the benefits, the requirements, and what your users see
  </Card>
</CardGroup>