---
title: Claude buttons
url: https://platform.claude.com/docs/en/manage-claude/oauth-apps/buttons
description: Add a Claude button for sign-in or Linked billing to your application.
---

<Warning>
  Claude Platform OAuth is a Beta Service: prerelease software provided under your agreement with Anthropic, such as the [Commercial Terms of Service](https://www.anthropic.com/legal/commercial-terms), and the [Service Specific Terms](https://www.anthropic.com/legal/service-specific-terms). Endpoints, parameters, and behavior can change during the beta. It might not be suitable for production use.
</Warning>

This page lists the words, HTML, CSS, colors, sizes, and logo of the [sign-in button](https://platform.claude.com/docs/en/manage-claude/oauth-apps/buttons#sign-in-with-claude) and the [Linked billing button](https://platform.claude.com/docs/en/manage-claude/oauth-apps/buttons#linked-billing). Both buttons have the same design.

## Sign-in button

For [signing in with Claude](https://platform.claude.com/docs/en/manage-claude/oauth-apps/sign-in-with-claude), put the button next to your other sign-in options. Use any of these phrases:

* Sign in with Claude
* Sign up with Claude
* Continue with Claude
* Log in with Claude
* Link your Claude account
* Link your Claude identity

The `href`, `/auth/claude` in the sample, points to your back end’s [route that starts the sign-in](https://platform.claude.com/docs/en/manage-claude/oauth-apps/sign-in-with-claude-flow#start-the-sign-in). For how you may use the Claude name and logo, see the [Linked Identity Terms](https://www.anthropic.com/legal/linked-identity-terms). The sample needs the [button CSS](https://platform.claude.com/docs/en/manage-claude/oauth-apps/buttons#copy-the-html-and-css).

<Accordion title="Sample HTML for the sign-in button">
  ```html sign-in-with-claude.html
  <a class="claude-button" href="/auth/claude">
    <svg xmlns="http://www.w3.org/2000/svg" viewBox="0 0 24 24" width="20" height="20" aria-hidden="true">
      <path fill="#D97757" d="M11.376 24L10.776 23.544L10.44 22.8L10.776 21.312L11.16 19.392L11.472 17.856L11.76 15.96
        L11.928 15.336L11.904 15.288L11.784 15.312L10.344 17.28L8.16 20.232L6.432 22.056
        L6.024 22.224L5.304 21.864L5.376 21.192L5.784 20.616L8.16 17.568L9.6 15.672L10.536 14.592
        L10.512 14.448H10.464L4.128 18.576L3 18.72L2.496 18.264L2.568 17.52L2.808 17.28L4.704 15.96
        L9.432 13.32L9.504 13.08L9.432 12.96H9.192L8.4 12.912L5.712 12.84L3.384 12.744L1.104 12.624
        L0.528 12.504L0 11.784L0.048 11.424L0.528 11.112L1.224 11.16L2.736 11.28L5.016 11.424
        L6.672 11.52L9.12 11.784H9.504L9.552 11.616L9.432 11.52L9.336 11.424L6.96 9.84L4.416 8.16
        L3.072 7.176L2.352 6.672L1.992 6.216L1.848 5.208L2.496 4.488L3.384 4.56L3.6 4.608
        L4.488 5.304L6.384 6.768L8.88 8.616L9.24 8.904L9.408 8.808V8.736L9.24 8.472L7.896 6.024
        L6.456 3.528L5.808 2.496L5.64 1.872C5.576 1.656 5.544 1.416 5.544 1.152L6.288 0.144001
        L6.696 0L7.704 0.144001L8.112 0.504001L8.736 1.92L9.72 4.152L11.28 7.176L11.736 8.088
        L11.976 8.904L12.072 9.168H12.24V9.024L12.36 7.296L12.6 5.208L12.84 2.52L12.912 1.752
        L13.296 0.840001L14.04 0.360001L14.616 0.624001L15.096 1.32L15.024 1.752L14.76 3.6
        L14.184 6.504L13.824 8.472H14.04L14.28 8.208L15.264 6.912L16.92 4.848L17.64 4.032
        L18.504 3.12L19.056 2.688H20.088L20.832 3.816L20.496 4.992L19.44 6.336L18.552 7.464
        L17.28 9.168L16.512 10.536L16.584 10.632H16.752L19.608 10.008L21.168 9.744L22.992 9.432
        L23.832 9.816L23.928 10.2L23.592 11.016L21.624 11.496L19.32 11.952L15.888 12.768
        L15.84 12.792L15.888 12.864L17.424 13.008L18.096 13.056H19.728L22.752 13.272L23.544 13.8
        L24 14.424L23.928 14.928L22.704 15.528L21.072 15.144L17.232 14.232L15.936 13.92H15.744
        V14.016L16.848 15.096L18.84 16.896L21.36 19.224L21.48 19.8L21.168 20.28L20.832 20.232
        L18.624 18.552L17.76 17.808L15.84 16.2H15.72V16.368L16.152 17.016L18.504 20.544
        L18.624 21.624L18.456 21.96L17.832 22.176L17.184 22.056L15.792 20.136L14.376 17.952
        L13.224 16.008L13.104 16.104L12.408 23.352L12.096 23.712L11.376 24Z"/>
    </svg>
    Sign in with Claude
  </a>
  ```
</Accordion>

## Linked billing button

For [Linked billing](https://platform.claude.com/docs/en/manage-claude/oauth-apps/linked-billing), use this phrase: **Link your Claude organization**.

The `href`, `/claude/billing/link` in the sample, points to your back end’s [route that starts the approval](https://platform.claude.com/docs/en/manage-claude/oauth-apps/linked-billing/link-and-bill-a-customer#send-them-to-approve). For how you may use the Claude name and logo, see the [Linked Billing Beta Terms](https://www.anthropic.com/legal/linked-billing-terms). The sample needs the [button CSS](https://platform.claude.com/docs/en/manage-claude/oauth-apps/buttons#copy-the-html-and-css).

<Accordion title="Sample HTML for the Link your Claude organization button">
  ```html link-your-claude-organization.html
  <a class="claude-button" href="/claude/billing/link">
    <svg xmlns="http://www.w3.org/2000/svg" viewBox="0 0 24 24" width="20" height="20" aria-hidden="true">
      <path fill="#D97757" d="M11.376 24L10.776 23.544L10.44 22.8L10.776 21.312L11.16 19.392L11.472 17.856L11.76 15.96
        L11.928 15.336L11.904 15.288L11.784 15.312L10.344 17.28L8.16 20.232L6.432 22.056
        L6.024 22.224L5.304 21.864L5.376 21.192L5.784 20.616L8.16 17.568L9.6 15.672L10.536 14.592
        L10.512 14.448H10.464L4.128 18.576L3 18.72L2.496 18.264L2.568 17.52L2.808 17.28L4.704 15.96
        L9.432 13.32L9.504 13.08L9.432 12.96H9.192L8.4 12.912L5.712 12.84L3.384 12.744L1.104 12.624
        L0.528 12.504L0 11.784L0.048 11.424L0.528 11.112L1.224 11.16L2.736 11.28L5.016 11.424
        L6.672 11.52L9.12 11.784H9.504L9.552 11.616L9.432 11.52L9.336 11.424L6.96 9.84L4.416 8.16
        L3.072 7.176L2.352 6.672L1.992 6.216L1.848 5.208L2.496 4.488L3.384 4.56L3.6 4.608
        L4.488 5.304L6.384 6.768L8.88 8.616L9.24 8.904L9.408 8.808V8.736L9.24 8.472L7.896 6.024
        L6.456 3.528L5.808 2.496L5.64 1.872C5.576 1.656 5.544 1.416 5.544 1.152L6.288 0.144001
        L6.696 0L7.704 0.144001L8.112 0.504001L8.736 1.92L9.72 4.152L11.28 7.176L11.736 8.088
        L11.976 8.904L12.072 9.168H12.24V9.024L12.36 7.296L12.6 5.208L12.84 2.52L12.912 1.752
        L13.296 0.840001L14.04 0.360001L14.616 0.624001L15.096 1.32L15.024 1.752L14.76 3.6
        L14.184 6.504L13.824 8.472H14.04L14.28 8.208L15.264 6.912L16.92 4.848L17.64 4.032
        L18.504 3.12L19.056 2.688H20.088L20.832 3.816L20.496 4.992L19.44 6.336L18.552 7.464
        L17.28 9.168L16.512 10.536L16.584 10.632H16.752L19.608 10.008L21.168 9.744L22.992 9.432
        L23.832 9.816L23.928 10.2L23.592 11.016L21.624 11.496L19.32 11.952L15.888 12.768
        L15.84 12.792L15.888 12.864L17.424 13.008L18.096 13.056H19.728L22.752 13.272L23.544 13.8
        L24 14.424L23.928 14.928L22.704 15.528L21.072 15.144L17.232 14.232L15.936 13.92H15.744
        V14.016L16.848 15.096L18.84 16.896L21.36 19.224L21.48 19.8L21.168 20.28L20.832 20.232
        L18.624 18.552L17.76 17.808L15.84 16.2H15.72V16.368L16.152 17.016L18.504 20.544
        L18.624 21.624L18.456 21.96L17.832 22.176L17.184 22.056L15.792 20.136L14.376 17.952
        L13.224 16.008L13.104 16.104L12.408 23.352L12.096 23.712L11.376 24Z"/>
    </svg>
    Link your Claude organization
  </a>
  ```
</Accordion>

## HTML and CSS

<Frame caption="The button in light and dark">
  ![Link your Claude organization button, light and dark, with the Claude logo before its words](https://platform.claude.com/docs/images/claude-link-button.svg)
</Frame>

The only parts of the button’s look that you may change are its size and whether you use the light or the dark button. The font, the colors, and the logo’s size compared with the words stay as [Colors and sizes](https://platform.claude.com/docs/en/manage-claude/oauth-apps/buttons#colors) shows them.

The button’s CSS and HTML fit into your page like this:

* **CSS:** The `<style>` block from **Button CSS** goes in your page’s `<head>`. If your Content Security Policy doesn’t allow inline styles, put the block’s rules in your style sheet instead.
* **HTML:** The `<a>` element from the sample HTML goes where the button appears. It holds the logo, so the button needs no Anthropic host in your Content Security Policy.
* **Dark button:** The `claude-button-dark` class, added beside `claude-button` on the element, gives the dark button.
* **Size:** To resize the button, change only the `font-size` line in **Button CSS**, not the size inside the `font` line.

<Accordion title="Button CSS">
  ```html claude-button.html
  <style>
    /* Each size is written as calc(Nem / 14), where N is its size in pixels
       when the text is 14 pixels. To make the button larger, change only font-size. */
    .claude-button {
      --claude-button-fill: #FFFFFF;
      --claude-button-fill-hover: #F5F4ED;
      --claude-button-text: #141413;
      --claude-button-border: #87867F;
      display: inline-flex;
      align-items: center;
      justify-content: center;
      gap: calc(10em / 14);
      box-sizing: border-box;
      min-height: calc(40em / 14);
      padding: calc(8em / 14) calc(12em / 14);
      border: 1px solid var(--claude-button-border);
      border-radius: calc(8em / 14);
      background: var(--claude-button-fill);
      font: 500 0.875rem/1.4286 ui-sans-serif, system-ui, -apple-system, "Segoe UI",
        Roboto, "Helvetica Neue", Arial, sans-serif;
      font-size: 0.875rem;
      letter-spacing: normal;
      text-transform: none;
      cursor: pointer;
    }
    .claude-button-dark {
      --claude-button-fill: #141413;
      --claude-button-fill-hover: #262624;
      --claude-button-text: #FAF9F5;
      --claude-button-border: #73726C;
    }
    .claude-button,
    .claude-button:link,
    .claude-button:visited,
    .claude-button:hover,
    .claude-button:focus,
    .claude-button:active {
      color: var(--claude-button-text);
      text-decoration: none;
    }
    .claude-button:hover {
      background: var(--claude-button-fill-hover);
    }
    .claude-button:focus-visible {
      outline: 2px solid var(--claude-button-text);
      outline-offset: 2px;
      box-shadow: 0 0 0 2px var(--claude-button-fill);
    }
    .claude-button svg {
      flex: none;
      width: calc(20em / 14);
      height: calc(20em / 14);
    }
    .claude-button path {
      fill: #D97757;
      stroke: none;
    }
  </style>
  ```
</Accordion>

If your route needs a form submission, such as a `POST`, use a `<button type="submit" class="claude-button">` inside a form in place of the `<a>` element. It holds the same logo and words. The form’s action is your route, and the same styles apply. If your Content Security Policy has a `form-action` directive, add `https://auth.claude.com` to it because your route redirects there.

A rule in your own style sheet, such as one for `.nav a`, can override the button’s styles. The button then doesn’t match the picture and the tables in [Colors and sizes](https://platform.claude.com/docs/en/manage-claude/oauth-apps/buttons#colors). To keep its design, write such a rule so that it skips elements with the `claude-button` class.

## Colors and sizes

The light and dark buttons use these colors:

| Part | Light button | Dark button |
| ----- | ----- | ----- |
| Background | `#FFFFFF` | `#141413` |
| Text | `#141413` | `#FAF9F5` |
| Border | `#87867F` | `#73726C` |
| Background on hover | `#F5F4ED` | `#262624` |
| Logo | `#D97757` | `#D97757` |

At the default font size of 14 pixels, on a page whose root font size is 16 pixels, the button has these sizes:

| Part | Size |
| ----- | ----- |
| Height | 40 pixels |
| Padding | 8 pixels above and below, 12 pixels at the sides |
| Corner radius | 8 pixels |
| Border | 1 pixel |
| Logo | 20 by 20 pixels |
| Gap between the logo and the words | 10 pixels |
| Text | 14 pixels, weight 500, in the system’s sans-serif font |
| Focus outline | 2 pixels in the text color, 2 pixels out from the button, with a 2-pixel ring in the fill color around the button |

Every size except the border and the focus outline scales with the button’s font size.

## Logo file

For a button built without HTML, such as in a mobile or desktop app, the logo is the following file, `claude-logo.svg`. That button takes the colors and sizes in [Colors and sizes](https://platform.claude.com/docs/en/manage-claude/oauth-apps/buttons#colors), scaled together as that section describes if you change its size. As in the sample HTML, hide the logo from screen readers in that button too, because the words already name it.

<Accordion title="claude-logo.svg">
  <File filename="claude-logo.svg" size="sm">
    ```xml
    <svg xmlns="http://www.w3.org/2000/svg" viewBox="0 0 24 24" width="24" height="24">
      <path fill="#D97757"
        d="M11.376 24L10.776 23.544L10.44 22.8L10.776 21.312L11.16 19.392L11.472 17.856L11.76 15.96
          L11.928 15.336L11.904 15.288L11.784 15.312L10.344 17.28L8.16 20.232L6.432 22.056
          L6.024 22.224L5.304 21.864L5.376 21.192L5.784 20.616L8.16 17.568L9.6 15.672L10.536 14.592
          L10.512 14.448H10.464L4.128 18.576L3 18.72L2.496 18.264L2.568 17.52L2.808 17.28L4.704 15.96
          L9.432 13.32L9.504 13.08L9.432 12.96H9.192L8.4 12.912L5.712 12.84L3.384 12.744L1.104 12.624
          L0.528 12.504L0 11.784L0.048 11.424L0.528 11.112L1.224 11.16L2.736 11.28L5.016 11.424
          L6.672 11.52L9.12 11.784H9.504L9.552 11.616L9.432 11.52L9.336 11.424L6.96 9.84L4.416 8.16
          L3.072 7.176L2.352 6.672L1.992 6.216L1.848 5.208L2.496 4.488L3.384 4.56L3.6 4.608
          L4.488 5.304L6.384 6.768L8.88 8.616L9.24 8.904L9.408 8.808V8.736L9.24 8.472L7.896 6.024
          L6.456 3.528L5.808 2.496L5.64 1.872C5.576 1.656 5.544 1.416 5.544 1.152L6.288 0.144001
          L6.696 0L7.704 0.144001L8.112 0.504001L8.736 1.92L9.72 4.152L11.28 7.176L11.736 8.088
          L11.976 8.904L12.072 9.168H12.24V9.024L12.36 7.296L12.6 5.208L12.84 2.52L12.912 1.752
          L13.296 0.840001L14.04 0.360001L14.616 0.624001L15.096 1.32L15.024 1.752L14.76 3.6
          L14.184 6.504L13.824 8.472H14.04L14.28 8.208L15.264 6.912L16.92 4.848L17.64 4.032
          L18.504 3.12L19.056 2.688H20.088L20.832 3.816L20.496 4.992L19.44 6.336L18.552 7.464
          L17.28 9.168L16.512 10.536L16.584 10.632H16.752L19.608 10.008L21.168 9.744L22.992 9.432
          L23.832 9.816L23.928 10.2L23.592 11.016L21.624 11.496L19.32 11.952L15.888 12.768
          L15.84 12.792L15.888 12.864L17.424 13.008L18.096 13.056H19.728L22.752 13.272L23.544 13.8
          L24 14.424L23.928 14.928L22.704 15.528L21.072 15.144L17.232 14.232L15.936 13.92H15.744
          V14.016L16.848 15.096L18.84 16.896L21.36 19.224L21.48 19.8L21.168 20.28L20.832 20.232
          L18.624 18.552L17.76 17.808L15.84 16.2H15.72V16.368L16.152 17.016L18.504 20.544
          L18.624 21.624L18.456 21.96L17.832 22.176L17.184 22.056L15.792 20.136L14.376 17.952
          L13.224 16.008L13.104 16.104L12.408 23.352L12.096 23.712L11.376 24Z"/>
    </svg>
    ```
  </File>
</Accordion>

## Next steps

<CardGroup cols={2}>
  <Card title="What your customers see" icon="browser" href="https://platform.claude.com/docs/en/manage-claude/oauth-apps/linked-billing/what-your-customers-see">
    The approval page, spend caps, and emails that your customers see, so that you can support them
  </Card>

  <Card title="Test and publish your app" icon="rocket" href="https://platform.claude.com/docs/en/manage-claude/oauth-apps/linked-billing/test-and-publish">
    For Linked billing: add test users, publish your app, and change or delete it
  </Card>
</CardGroup>