---
title: OAuth endpoints and parameters
url: https://platform.claude.com/docs/en/manage-claude/oauth-apps/endpoints-and-parameters
description: The endpoints, parameters, scopes, OAuth tokens, lifetimes, and errors of Claude Platform OAuth, in the order a request uses them.
---

<Warning>
  Claude Platform OAuth is a Beta Service: prerelease software provided under your agreement with Anthropic, such as the [Commercial Terms of Service](https://www.anthropic.com/legal/commercial-terms), and the [Service Specific Terms](https://www.anthropic.com/legal/service-specific-terms). Endpoints, parameters, and behavior can change during the beta. It might not be suitable for production use.
</Warning>

In request order, this page lists the values that [Claude Platform OAuth](https://platform.claude.com/docs/en/manage-claude/oauth-apps/overview) requests use and then the [terms used on these pages](https://platform.claude.com/docs/en/manage-claude/oauth-apps/endpoints-and-parameters#terms). For sign-in requests, also use [Sign-in scopes, tokens, and claims](https://platform.claude.com/docs/en/manage-claude/oauth-apps/sign-in-with-claude-scopes-tokens-and-claims) and follow that page where the two differ.

## Endpoints

| Endpoint | URL |
| ----- | ----- |
| Authorization endpoint (the approval page) | `https://auth.claude.com/oauth/authorize` |
| Pushed authorization request (PAR) endpoint | `https://auth.claude.com/v1/oauth/par` |
| Token endpoint | `https://auth.claude.com/v1/oauth/token` |
| Revocation endpoint | `https://auth.claude.com/v1/oauth/revoke` |
| Claude API ([user profiles](https://platform.claude.com/docs/en/manage-claude/user-profiles) and requests that bill a customer) | `https://api.anthropic.com` |

## Client authentication

`auth.claude.com` authenticates your app with a variation of the `private_key_jwt` method ([RFC 7523](https://www.rfc-editor.org/rfc/rfc7523)). Your identity provider, not your app, issues and signs the client assertion. Its `iss` is your identity provider’s issuer. Its `aud` is your app’s configured audience, not your client ID or the full URL of the endpoint. `auth.claude.com` checks it against the keys registered for that issuer and your app’s settings.

Send these parameters in the body of every `POST` request to the PAR, token, and revocation endpoints.

| Parameter | Value |
| ----- | ----- |
| `client_id` | Your OAuth app’s client ID, required even with a client assertion |
| `client_assertion_type` | `urn:ietf:params:oauth:client-assertion-type:jwt-bearer` |
| `client_assertion` | A JWT from your identity provider with the claims in [Client assertion claims](https://platform.claude.com/docs/en/manage-claude/oauth-apps/endpoints-and-parameters#client-assertion-claims) |

These rules apply to each request:

* **Body:** It can be JSON or form-encoded (`application/x-www-form-urlencoded`). Set the `Content-Type` header to match.
* **Query string:** `auth.claude.com` rejects credentials in a URL query string.
* **HTTP Basic:** Don’t send an HTTP Basic `Authorization` header. `auth.claude.com` doesn’t read credentials from it, and the PAR endpoint can refuse a request that has one.

This page shows client assertions. A confidential client can use a [client secret](https://platform.claude.com/docs/en/manage-claude/oauth-apps/sign-in-with-claude-setup#use-a-client-secret) instead: send `client_secret` in the request body in place of `client_assertion_type` and `client_assertion`.

### Client assertion claims

A client assertion must contain these claims. The values to match are in your app’s [client authentication settings](https://platform.claude.com/docs/en/manage-claude/oauth-apps/linked-billing/set-up-your-app#set-up-client-authentication).

| Claim | Requirement |
| ----- | ----- |
| `iss` | Your identity provider’s issuer URL, exactly as registered through [Workload Identity Federation](https://platform.claude.com/docs/en/manage-claude/workload-identity-federation) |
| `sub` | Your back end’s subject. If your app’s settings have a subject pattern, the subject must match it. |
| `aud` | Exactly one audience: the value in your app’s settings, not the full URL of the endpoint you call |
| `iat` | The time your identity provider issued the JWT |
| `exp` | The expiry time, no more than your issuer’s [maximum lifetime](https://platform.claude.com/docs/en/manage-claude/wif-reference#jwt-verification) after `iat` (1 hour by default) |

A client assertion’s header and signature must also meet these rules:

* **Algorithm:** `RS256`, `RS384`, `RS512`, `ES256`, `ES384`, `ES512`, `PS256`, `PS384`, or `PS512`, the same list as in the [WIF reference](https://platform.claude.com/docs/en/manage-claude/wif-reference#jwt-verification). `auth.claude.com` rejects any other, including the HMAC algorithms (`HS256`, `HS384`, `HS512`) and `none`.
* **Key ID:** The header’s `kid` must name a key in your JWKS. If that key declares an `alg`, it must be the algorithm that signed the assertion.
* **Your JWKS:** Every signing key must have a `kid`. A key without one makes the whole set unusable.

An assertion’s payload looks like this. Its `aud` is your app’s own **Expected audience**, from the app’s **Client authentication** tab:

```json
{
  "iss": "https://idp.example.com",
  "sub": "workload:prod:claude-integration-backend",
  "aud": "https://auth.claude.com",
  "iat": 1791230000,
  "exp": 1791230300
}
```

`auth.claude.com` accepts any JWT from your identity provider that matches your app’s subject pattern and claim conditions. To narrow them, see [Set up client authentication](https://platform.claude.com/docs/en/manage-claude/oauth-apps/linked-billing/set-up-your-app#set-up-client-authentication).

## Authorization requests

To build the approval flow that uses these values, see [Send the customer to approve](https://platform.claude.com/docs/en/manage-claude/oauth-apps/linked-billing/link-and-bill-a-customer#send-them-to-approve).

### Authorization request parameters

Send these parameters and the ones in [Client authentication](https://platform.claude.com/docs/en/manage-claude/oauth-apps/endpoints-and-parameters#client-authentication) to the PAR endpoint.

| Parameter | Description |
| ----- | ----- |
| `response_type` | The value `code` |
| `client_id` | Your OAuth app’s client ID |
| `redirect_uri` | A URI that exactly matches a registered redirect URI, up to 2,048 characters |
| `scope` | `billing:attribution` or `billing:attribution offline_access`. See [what each scope allows](https://platform.claude.com/docs/en/manage-claude/oauth-apps/endpoints-and-parameters#scopes). |
| `state` | A random, single-use value, up to 2,048 characters, that you check on the callback |
| `code_challenge` | `BASE64URL(SHA256(code_verifier))` without padding, where the `code_verifier` is 43 to 128 characters |
| `code_challenge_method` | The value `S256` |
| `connection_type` | The value `organization_shared`. An administrator approves the connection for a whole organization. |
| `connection_auth_target` | The value `platform`. The connection’s requests route to the owner of the OAuth app. |
| `user_profile_id` | The ID of a user profile in your organization that represents the customer and that isn’t archived |

The PAR endpoint returns HTTP 201 with `request_uri` and `expires_in`. Then, send the person’s browser to the authorization endpoint with only these two parameters:

| Parameter | Value |
| ----- | ----- |
| `client_id` | Your OAuth app’s client ID |
| `request_uri` | The value that the PAR endpoint returned |

After the person approves, `auth.claude.com` redirects the browser to your `redirect_uri` with these query parameters:

| Parameter | Value |
| ----- | ----- |
| `code` | The authorization code to exchange at the token endpoint |
| `state` | The `state` value that you sent. Check that it matches. |
| `iss` | `https://identity.anthropic.com/users`, which differs from the endpoints’ host. Check that it’s present and matches. |

### Scopes

| Scope | Description |
| ----- | ----- |
| `billing:attribution` | A connection that lets you bill a customer’s Claude organization for the Claude API requests that the customer directs you to make. Send it alone or with `offline_access`. |
| `offline_access` | Also gives your app a refresh token. On a billing connection, send it only together with `billing:attribution`. |
| `org:billing_attribution` | Deprecated: use `billing:attribution`. See [If you still use the deprecated scope](https://platform.claude.com/docs/en/manage-claude/oauth-apps/linked-billing/set-up-your-app#if-you-still-use-the-deprecated-scope). |

### Redirect URI rules

* Each `redirect_uri` must exactly match a URI registered on your app. There’s no wildcard or prefix matching. The one exception is a local-development URI registered with an asterisk as the port, such as `http://localhost:*/callback`, which matches any port.
* Every redirect URI must use HTTPS and must not contain a fragment. Local-development URIs on `localhost`, `127.0.0.1`, or `[::1]` may use HTTP.
* You can register up to 10 redirect URIs for each app.
* `auth.claude.com` sends errors to your redirect URI only when the `redirect_uri` matches a registered URI. For any other `redirect_uri`, it doesn’t redirect the browser.

## OAuth tokens

### Token request and response

To exchange a code, send these parameters to the [token endpoint](https://platform.claude.com/docs/en/manage-claude/oauth-apps/endpoints-and-parameters#endpoints):

| Parameter | Value |
| ----- | ----- |
| `grant_type` | `authorization_code` |
| `code` | The code from the callback |
| `redirect_uri` | The same `redirect_uri` that you sent in the authorization request |
| `code_verifier` | The PKCE code verifier |
| `client_id`, `client_assertion_type`, `client_assertion` | As in [Client authentication](https://platform.claude.com/docs/en/manage-claude/oauth-apps/endpoints-and-parameters#client-authentication) |

To refresh, send `grant_type` set to `refresh_token`, the `refresh_token`, and the parameters in [Client authentication](https://platform.claude.com/docs/en/manage-claude/oauth-apps/endpoints-and-parameters#client-authentication). Each refresh token works once, and a billing connection has rules of its own: see the next section and [If a refresh fails](https://platform.claude.com/docs/en/manage-claude/oauth-apps/linked-billing/credential-for-each-customer#if-a-refresh-fails).

### OAuth tokens for a billing connection

For a `billing:attribution` connection, a refresh must not send a `scope` parameter. Both grants return these fields:

| Response field | Value |
| ----- | ----- |
| `access_token` | The connection’s access token |
| `token_type` | `Bearer` |
| `expires_in` | Seconds until the access token expires, at most `3600` |
| `scope` | Always `workspace:inference`, not the scope that you asked for |
| `connection_id` | The connection ID, for example `ocon_01HV9Z`. Only the `authorization_code` grant returns it. |
| `refresh_token` | Returned only when the customer approved `offline_access`. A refresh returns a new one, which replaces the one you sent. |
| `refresh_token_expires_in` | Seconds until `refresh_token` expires. Absent when there’s no `refresh_token`. |

The access token authenticates as your app’s [operator service account](https://platform.claude.com/docs/en/manage-claude/oauth-apps/endpoints-and-parameters#terms), in the app’s [default workspace](https://platform.claude.com/docs/en/manage-claude/oauth-apps/linked-billing/set-up-your-app#default-workspace), which the API calls its `connection_token_workspace_id` setting. On `/v1/messages` and `/v1/chat/completions`, a request with it is billed to that connection’s customer. It works only on the endpoints listed in [Call Claude with a customer’s access token](https://platform.claude.com/docs/en/manage-claude/oauth-apps/linked-billing/credential-for-each-customer#call-claude-with-a-token), and any other endpoint refuses it. How to use, refresh, and recover these tokens is in [Use a separate credential for each customer](https://platform.claude.com/docs/en/manage-claude/oauth-apps/linked-billing/credential-for-each-customer).

Each of these events revokes a `billing:attribution` connection’s tokens, the current access token included:

* The customer or you unlink.
* The customer approves a new authorization request with different scopes for the same user profile, and you exchange its code. The new connection replaces the earlier one.
* The workspace that the tokens run in is archived.
* A refresh token that a refresh replaced is sent again more than 30 seconds later.
* You revoke one of the connection’s tokens at the [revocation endpoint](https://platform.claude.com/docs/en/manage-claude/oauth-apps/endpoints-and-parameters#revocation).

### Lifetimes

| Item | Lifetime |
| ----- | ----- |
| `request_uri` from the PAR endpoint | 10 minutes, single use |
| Authorization code | 5 minutes, single use |
| `access_token` | Up to 1 hour |
| `refresh_token` | Up to 1 year from the code exchange. A refresh doesn’t extend it. |

Where a response gives `expires_in` or `refresh_token_expires_in`, read the lifetime from it rather than from this table.

### Revocation

Send revocation requests to the revocation endpoint, `https://auth.claude.com/v1/oauth/revoke`. Besides tokens, it accepts connection and user profile IDs. To unlink a customer or link them again, see [Manage linked customers](https://platform.claude.com/docs/en/manage-claude/oauth-apps/linked-billing/manage-customers). Send the parameters in [Client authentication](https://platform.claude.com/docs/en/manage-claude/oauth-apps/endpoints-and-parameters#client-authentication) and exactly one of these:

| Parameter | What it ends |
| ----- | ----- |
| `connection_id` | One of your app’s connections, given as an `ocon_` ID |
| `user_profile_id` | All of your app’s connections on one user profile, given as a `uprof_` ID |
| `token` | The connection that an access token or refresh token belongs to, and all of that connection’s tokens |

An access token from a connection approved with the deprecated `org:billing_attribution` scope is an exception: sending it ends only that token. To end that connection, send `connection_id` or `user_profile_id`.

`auth.claude.com` accepts `token_type_hint` and ignores it.

The endpoint returns HTTP 200 and the IDs of the connections that the request ended:

```json
{
  "revoked_connection_ids": ["ocon_01HV9Z"]
}
```

The list is empty in any of these cases, and the response doesn’t say which:

* The token or ID is unknown or belongs to another app.
* The connection has already ended.
* The request ended a token but no connection.

After a connection ends, the Claude API refuses requests that bill that customer with `user_profile_billing_not_authorized`, and the connection’s tokens stop working. An access token from a connection approved with the deprecated scope might instead work until it expires.

## Protocol errors

### Errors on the redirect

`auth.claude.com` returns errors as `error`, `error_description`, `state`, and `iss` query parameters on your redirect URI. They are standard OAuth 2.0 errors ([RFC 6749](https://www.rfc-editor.org/rfc/rfc6749)), except `user_profile_already_linked`.

| Error | When |
| ----- | ----- |
| `access_denied` | The person declined or can’t approve this request. See [`access_denied`](https://platform.claude.com/docs/en/manage-claude/oauth-apps/linked-billing/errors#access-denied). |
| `server_error` | `auth.claude.com` failed to process the request. Ask the person to try again. |
| `user_profile_already_linked` | The customer’s organization is already linked to your app through a different user profile, or the user profile is already linked to your app through a different organization. See [`user_profile_already_linked`](https://platform.claude.com/docs/en/manage-claude/oauth-apps/linked-billing/errors#user-profile-already-linked). |

If the `request_uri` has expired or was already used, `auth.claude.com` displays an error page and doesn’t redirect the browser. Start again with a new pushed authorization request.

### Errors from the PAR and token endpoints

These endpoints return a JSON body with `error` and `error_description`.

| Error | When |
| ----- | ----- |
| `invalid_request` | A required parameter is missing or invalid, such as a missing `state`, a missing PKCE challenge, or a `user_profile_id` that isn’t an active user profile in your organization |
| `invalid_client` | The client ID is unknown, or the client assertion failed a check in [Client assertion claims](https://platform.claude.com/docs/en/manage-claude/oauth-apps/endpoints-and-parameters#client-assertion-claims). Your app’s **Client authentication history** in the Claude Console says which check failed. |
| `invalid_scope` | The scope isn’t allowed for this app, a refresh of a billing connection sent a `scope` parameter, or `billing:attribution` was removed from your app. In the last case, a code exchange also uses up the code. |
| `invalid_grant` | At the code exchange: the code expired or was already used, the person who approved has signed out, or the code doesn’t match the `redirect_uri` or `code_verifier`. A mismatch uses up the code. |
| `invalid_grant` | At the code exchange: the customer approved again with the same scopes while their connection has a refresh token. See [If a customer approves again](https://platform.claude.com/docs/en/manage-claude/oauth-apps/linked-billing/link-and-bill-a-customer#if-a-customer-approves-again). |
| `invalid_grant` | On a refresh: see [If a refresh fails](https://platform.claude.com/docs/en/manage-claude/oauth-apps/linked-billing/credential-for-each-customer#if-a-refresh-fails) |
| `unauthorized_client` | Your app isn’t set up for this request. It uses up no code and revokes no refresh token. See [`unauthorized_client`](https://platform.claude.com/docs/en/manage-claude/oauth-apps/linked-billing/errors#code-exchange-unauthorized-client) or, for a refresh, [If a refresh fails](https://platform.claude.com/docs/en/manage-claude/oauth-apps/linked-billing/credential-for-each-customer#if-a-refresh-fails). |
| `user_profile_already_linked` | From the token endpoint: between the approval and the exchange, the profile or the organization was linked another way |

Some responses come in another format, which might not be JSON. That happens when `auth.claude.com` rate-limits a request or has an outage. It also happens for an unknown `grant_type` or a parameter that’s too long. Handle a response without a string `error` by its status, using the first row that fits:

| Status | What to do |
| ----- | ----- |
| Any status, on a refresh | Follow [If a refresh fails](https://platform.claude.com/docs/en/manage-claude/oauth-apps/linked-billing/credential-for-each-customer#if-a-refresh-fails). |
| `501` | Anthropic has turned the endpoint off. Don’t retry. |
| `429` or `5xx` | Retry with backoff, and wait at least as long as any `retry-after` header says. Send each retry from your own code: an HTTP client’s automatic retries might not run for such a response. |
| Any other status | Treat it as a fault in the request. |

### Errors from the revocation endpoint

For most refusals, the revocation endpoint returns HTTP 400 and a JSON body with `error` and `error_description`.

| Error | When |
| ----- | ----- |
| `invalid_request` | A parameter is missing or invalid: none or more than one of `token`, `connection_id`, and `user_profile_id`, a malformed ID, or a credential in the URL query string |
| `invalid_request` | The user profile has too many connections for one request. It might have ended some, so end the rest with each `connection_id`. |
| `invalid_client` | `auth.claude.com` couldn’t authenticate your app. Check your client assertion against [Client assertion claims](https://platform.claude.com/docs/en/manage-claude/oauth-apps/endpoints-and-parameters#client-assertion-claims). Your app’s **Client authentication history** doesn’t record this endpoint. |
| `unauthorized_client` | Your app isn’t set up for this request. Contact [Anthropic support](https://support.claude.com/en/articles/9015913-how-to-get-support) or your Anthropic account team if you have one. |

Other refusals carry only a status, and their body might not be JSON. When such a body is JSON, its `error` is an object, not a string:

| Status | When | What to do |
| ----- | ----- | ----- |
| `400` | A parameter is longer than its limit | Correct the request. Don’t retry. |
| `429` | Too many failed requests came from your IP address | Retry with backoff. |
| `500` | `auth.claude.com` failed to process the request | Retry with backoff. If it keeps happening, contact support or your account team. |
| `501` | Anthropic has turned the endpoint off | Don’t retry. Contact support or your account team. |
| `503` | The request didn’t finish, and anything it ended stays ended | Retry with backoff. Use the same parameters and a new client assertion. |

A retry after a `503` finishes the rest, and its list leaves out connections that the earlier request ended. With `connection_id`, retry at any time. With `user_profile_id`, retry within a day. After a day, a retry still ends active connections. It doesn’t revoke what’s left of the connections that the failed request ended, such as their OAuth tokens. To revoke that, send each stored `connection_id`.

### Billing errors

The Claude API’s errors for requests that bill a customer or that use a customer’s access token are in [Linked billing errors](https://platform.claude.com/docs/en/manage-claude/oauth-apps/linked-billing/errors#while-billing).

## Standards

| Standard | Where it applies |
| ----- | ----- |
| [OAuth 2.0 (RFC 6749)](https://www.rfc-editor.org/rfc/rfc6749) | The authorization code flow, the token endpoint, and error responses |
| [PKCE (RFC 7636)](https://www.rfc-editor.org/rfc/rfc7636) | Required with `S256` on every authorization request |
| [Pushed authorization requests (RFC 9126)](https://www.rfc-editor.org/rfc/rfc9126) | Required for Linked billing |
| [Authorization server issuer identification (RFC 9207)](https://www.rfc-editor.org/rfc/rfc9207) | The `iss` parameter on every redirect to your app |
| [Token revocation (RFC 7009)](https://www.rfc-editor.org/rfc/rfc7009) | The revocation endpoint, which also takes connection and user profile IDs |
| [JWT client authentication (RFC 7523)](https://www.rfc-editor.org/rfc/rfc7523) | Client authentication at the PAR, token, and revocation endpoints |

## Terms used on these pages

These meanings apply only to Claude Platform OAuth.

| Term | Meaning |
| ----- | ----- |
| Claude organization | An organization account with Anthropic. Your company has one, and so does each customer that links its organization for billing. |
| Administrator | A member of a Claude organization with the Admin or Billing role |
| OAuth app | The registration in your Claude organization that identifies your product to `auth.claude.com`. It has a client ID, name, logo, homepage, and redirect URIs. |
| Identity provider | The service in your own infrastructure that signs short-lived JWTs for your back end and publishes its public keys as a JSON Web Key Set (JWKS). It’s never Anthropic. |
| Client assertion | A short-lived JWT that your identity provider signs and that your back end sends to authenticate your OAuth app |
| Pushed authorization request (PAR) | A request in which your back end sends the authorization parameters to `auth.claude.com` and gets a `request_uri` to use in the browser redirect |
| Workload Identity Federation | The Claude Console feature where your organization registers your identity provider so that Anthropic accepts JWTs signed with your keys |
| User profile | A record in your own Claude organization that stands for one of your customers |
| Connection | The record of a link to your app, with an ID that starts with `ocon_`. A customer’s connection ties their Claude organization to one of your user profiles. A [sign-in connection](https://platform.claude.com/docs/en/manage-claude/oauth-apps/sign-in-with-claude-connections) ties a person’s Claude account to your app. |
| Service account | A non-human account in your Claude organization. Your app’s operator service account is the one your back end authenticates as to bill a customer. |
| Connection’s OAuth tokens | The access token that `auth.claude.com` returns for a connection and the refresh token it returns with `offline_access`. A customer’s access token can bill only that customer. A sign-in connection’s access token can’t bill anyone. |
