---
title: Link and bill a customer
url: https://platform.claude.com/docs/en/manage-claude/oauth-apps/linked-billing/link-and-bill-a-customer
description: Send a customer to approve your OAuth app, save the connection, and bill Claude API requests to their Claude organization.
featureMetadata:
  status: beta
  betaHeader: user-profiles-billing-2026-10-01
  supportedModels:
    - claude-fable-5-2
    - claude-mythos-5-2
    - claude-fable-5-1
    - claude-mythos-5-1
    - claude-fable-5
    - claude-mythos-5
    - claude-mythos-preview
    - claude-opus-5-6
    - claude-opus-5-5
    - claude-opus-5
    - claude-sonnet-5-6
    - claude-sonnet-5-5
    - claude-sonnet-5
    - claude-haiku-5-5
    - claude-haiku-4-5-20251001
    - claude-opus-4-8
    - claude-opus-4-7
    - claude-opus-4-6
    - claude-sonnet-4-6
    - claude-opus-4-5-20251101
  supportedPlatforms:
    Claude API:
      availability: beta
      note: Only requests that send `billing_policy` need the beta header.
---

<Warning>
  Claude Platform OAuth is a Beta Service: prerelease software provided under your agreement with Anthropic, such as the [Commercial Terms of Service](https://www.anthropic.com/legal/commercial-terms), and the [Service Specific Terms](https://www.anthropic.com/legal/service-specific-terms). Endpoints, parameters, and behavior can change during the beta. It might not be suitable for production use.
</Warning>

This page shows how to build Linked billing into your product. A customer approves your app once, which creates a connection between their Claude organization and one of your user profiles. After that, your back end bills the customer by sending requests as your own [operator service account](https://platform.claude.com/docs/en/manage-claude/oauth-apps/linked-billing/set-up-your-app#service-account), naming the customer’s [user profile](https://platform.claude.com/docs/en/manage-claude/user-profiles). You try the flow first on a test customer, a second organization of your own. For how the feature works and whether it fits your product, see [Linked billing](https://platform.claude.com/docs/en/manage-claude/oauth-apps/linked-billing).

## Before you begin

You need these:

* **An app set up for Linked billing:** It needs client authentication, an operator service account, and a default workspace: see [Set up your app for Linked billing](https://platform.claude.com/docs/en/manage-claude/oauth-apps/linked-billing/set-up-your-app).
* **A test customer:** A second Claude organization of yours, so that you can check which organization pays. The test customer must pay Anthropic directly, through invoiced billing or [credit that can pay for these requests](https://platform.claude.com/docs/en/manage-claude/oauth-apps/linked-billing#which-credits-can-pay).
* **A test user:** A person with the Admin or Billing role in the test customer’s organization, who approves for it. Until your app is live, only people on its **Test users** list can link it. [Add this person’s Claude email address](https://platform.claude.com/docs/en/manage-claude/oauth-apps/linked-billing/test-and-publish#add-test-users) to that list.

### Sample setup

The samples read these values:

| Samples | What they need | Where it comes from |
| ----- | ----- | ----- |
| SDK and CLI | Your operator service account’s federation settings, in environment variables, including the federation JWT’s file in `ANTHROPIC_IDENTITY_TOKEN_FILE` | [Construct the SDK client](https://platform.claude.com/docs/en/manage-claude/workload-identity-federation#construct-the-sdk-client) |
| cURL requests to the Claude API | Your service account’s access token, in `ANTHROPIC_AUTH_TOKEN` | [Authenticate from your workload](https://platform.claude.com/docs/en/manage-claude/workload-identity-federation#authenticate-from-your-workload) |
| Requests to `auth.claude.com` | A client assertion: a JWT for your app’s **Expected audience**, in the file that `CLIENT_ASSERTION_FILE` names or in place of `YOUR_CLIENT_ASSERTION_JWT` | Your identity provider |
| All | Your app’s client ID and redirect URI, in place of the sample’s client ID and redirect URI | Your app’s page in the Claude Console |

Set `ANTHROPIC_AUTH_TOKEN` only where the cURL samples run. Where the SDK and CLI samples run, unset it and `ANTHROPIC_API_KEY`, because [each one takes priority over federation](https://platform.claude.com/docs/en/manage-claude/workload-identity-federation#credential-precedence).

The client assertion and the federation JWT usually need different audiences, so keep them in separate files: see [when the two audiences differ](https://platform.claude.com/docs/en/manage-claude/oauth-apps/linked-billing/link-and-bill-a-customer#if-the-audiences-differ). The samples that use `CLIENT_ASSERTION_FILE` read it for each request, because the JWT in it rotates.

## Choose the user profile

A [user profile](https://platform.claude.com/docs/en/manage-claude/user-profiles) is a record in your own organization that stands for one of your customers. A request that bills the customer carries the profile’s ID, which tells Anthropic whom to bill. You can link a profile that you already have, unless it’s archived, and linking doesn’t change its ID or usage history.

Within one app, a customer’s Claude organization can link to only one of your profiles, and a profile can link to only one organization. Decide which profile stands for which organization before you link your first customer. The organization is the one that your customer selects when they approve, so ask them how their teams use Claude organizations:

* **Several teams share one Claude organization:** Use one profile for all of the teams.
* **Each team has its own Claude organization:** Use one profile for each organization.

If the customer selects an organization that’s already linked to another of your profiles, the approval is refused: see [`user_profile_already_linked` in Linked billing errors](https://platform.claude.com/docs/en/manage-claude/oauth-apps/linked-billing/errors#user-profile-already-linked).

Two cases change the profile that you create: [If you have a profile for each person](https://platform.claude.com/docs/en/manage-claude/oauth-apps/linked-billing/link-and-bill-a-customer#if-you-have-a-profile-for-each-person) and [If you resell API access](https://platform.claude.com/docs/en/manage-claude/oauth-apps/linked-billing/link-and-bill-a-customer#if-you-resell-api-access).

## Link the customer

<Frame>
  ![Sequence diagram: the customer approves at auth.claude.com, then your back end gets a connection and OAuth tokens](https://platform.claude.com/docs/images/linked-billing-link-flow.svg)

  Three participants side by side: the customer's browser, your back end, and auth.claude.com, with time running down. Step 1: your back end creates the user profile once and stores its ID. Step 2: the person clicks the link button, and the browser sends the click to your back end. Your back end sends a pushed authorization request to auth.claude.com, gets back a request\_uri, and redirects the browser to the approval page. In the browser, the person signs in to auth.claude.com, selects the organization, and approves. Step 3: auth.claude.com redirects the browser back with a code, and the browser delivers the code to your back end. Your back end checks state and iss, sends the code to auth.claude.com in the code exchange, and gets back the connection ID and OAuth tokens, which it stores.
</Frame>

### Create the user profile

Create one user profile for each Claude organization that will link, as you mapped them in [Choose the user profile](https://platform.claude.com/docs/en/manage-claude/oauth-apps/linked-billing/link-and-bill-a-customer#choose-the-user-profile). Skip this step for a profile that you already have. Send a name and your own ID for the customer (`reference_id`). Create the profile once, and store its ID with the customer’s record: each create request makes a new profile, even with the same `reference_id`.

If Anthropic has [limited your organization to billing customers](https://platform.claude.com/docs/en/manage-claude/oauth-apps/linked-billing#limited-to-billing-customers), also send `"access_type": "passthrough"`, which the samples leave out. Without it, you can’t bill the profile. For a profile that you already have, [update its `access_type`](https://platform.claude.com/docs/en/manage-claude/user-profiles/manage-profiles#update-a-profile) instead.

<CodeGroup>
  ```bash cURL
  curl https://api.anthropic.com/v1/user_profiles \
    -H "authorization: Bearer $ANTHROPIC_AUTH_TOKEN" \
    -H "anthropic-version: 2026-10-21" \
    -H "content-type: application/json" \
    -d '{
      "name": "Example Customer Inc.",
      "external_user_details": {"reference_id": "cust_2abc3def"}
    }'
  ```

  ```bash CLI
  ant user-profiles create \
    --name "Example Customer Inc." \
    --external-user-details.reference-id cust_2abc3def
  ```

  ```python Python
  client = anthropic.Anthropic()

  profile = client.user_profiles.create(
      name="Example Customer Inc.",
      external_user_details={"reference_id": "cust_2abc3def"},
  )

  print(profile.id)
  ```

  ```typescript TypeScript
  const client = new Anthropic();

  const profile = await client.userProfiles.create({
    name: "Example Customer Inc.",
    external_user_details: { reference_id: "cust_2abc3def" }
  });

  console.log(profile.id);
  ```

  ```csharp C#
  AnthropicClient client = new();

  var profile = await client.UserProfiles.Create(
      new()
      {
          Name = "Example Customer Inc.",
          ExternalUserDetails = new() { ReferenceID = "cust_2abc3def" },
      }
  );

  Console.WriteLine(profile.ID);
  ```

  ```go Go
  client := anthropic.NewClient()

  profile, err := client.UserProfiles.New(context.Background(), anthropic.UserProfileNewParams{
  	Name: anthropic.String("Example Customer Inc."),
  	ExternalUserDetails: anthropic.UserProfileExternalUserDetailsParams{
  		ReferenceID: anthropic.String("cust_2abc3def"),
  	},
  })
  if err != nil {
  	log.Fatal(err)
  }

  fmt.Println(profile.ID)
  ```

  ```java Java
  import com.anthropic.models.userprofiles.UserProfileCreateParams;
  import com.anthropic.models.userprofiles.UserProfileExternalUserDetailsParams;

  void main() {
      AnthropicClient client = AnthropicOkHttpClient.fromEnv();

      var params = UserProfileCreateParams.builder()
          .name("Example Customer Inc.")
          .externalUserDetails(UserProfileExternalUserDetailsParams.builder()
              .referenceId("cust_2abc3def")
              .build())
          .build();
      var profile = client.userProfiles().create(params);

      IO.println(profile.id());
  }
  ```

  ```php PHP
  $client = new Client();

  $profile = $client->userProfiles->create(
      name: 'Example Customer Inc.',
      externalUserDetails: ['referenceID' => 'cust_2abc3def'],
  );

  echo $profile->id, PHP_EOL;
  ```

  ```ruby Ruby
  client = Anthropic::Client.new

  profile = client.user_profiles.create(
    name: "Example Customer Inc.",
    external_user_details: { reference_id: "cust_2abc3def" }
  )

  puts(profile.id)
  ```

  ```rust Rust
  use anthropic::{
      Client,
      types::user_profiles::{UserProfileCreateParams, UserProfileExternalUserDetailsParams},
  };

  #[tokio::main]
  async fn main() -> anthropic::Result<()> {
      let client = Client::from_env()?;

      let details = UserProfileExternalUserDetailsParams::new().reference_id("cust_2abc3def");
      let params = UserProfileCreateParams::new()
          .name("Example Customer Inc.")
          .external_user_details(details);
      let profile = client.user_profiles().create(params).await?;

      println!("{}", profile.id);
      Ok(())
  }
  ```
</CodeGroup>

The response holds the profile’s `id`, such as `uprof_01HV9Z`.

### Send the customer to approve

Add a [Link your Claude organization button](https://platform.claude.com/docs/en/manage-claude/oauth-apps/buttons#linked-billing) to your product, where your customers manage billing or integrations. Its HTML, colors, and logo are ready to copy.

The approval page offers only the organizations of the signed-in Claude account, and the organization that the customer selects pays. For what to show beside the button, see [What to tell your customers](https://platform.claude.com/docs/en/manage-claude/oauth-apps/linked-billing/link-and-bill-a-customer#what-to-tell-your-customers).

When the customer clicks the button, do these three things in your back end:

1. **Create a `state` value and a PKCE code verifier,** a random secret that proves your back end started this approval. Store both on your back end, tied to the browser session and the customer’s record.
2. **Send a pushed authorization request** to `auth.claude.com`, which passes the approval’s details from your back end instead of through the browser.
3. **Redirect the browser** to `https://auth.claude.com/oauth/authorize` with your `client_id` and the `request_uri` from the response. A `request_uri` works once and expires after 10 minutes, so send a new pushed authorization request for each click.

No SDK covers `auth.claude.com`, so the samples for these steps call it over HTTP:

<CodeGroup exclude="shell:CLI">
  ```bash cURL
  curl https://auth.claude.com/v1/oauth/par \
    -H "content-type: application/json" \
    -d @- <<'JSON'
  {
    "response_type": "code",
    "client_id": "clid_01ABcDeFgHiJkLmNoPqRsTuV",
    "redirect_uri": "https://app.example.com/claude/billing/callback",
    "scope": "billing:attribution",
    "connection_type": "organization_shared",
    "connection_auth_target": "platform",
    "user_profile_id": "uprof_01HV9Z",
    "state": "RANDOM_STATE",
    "code_challenge": "BASE64URL_SHA256_OF_VERIFIER",
    "code_challenge_method": "S256",
    "client_assertion_type": "urn:ietf:params:oauth:client-assertion-type:jwt-bearer",
    "client_assertion": "YOUR_CLIENT_ASSERTION_JWT"
  }
  JSON
  ```

  <CodeGroupItem language="CLI">
    The `ant` CLI has no command for `auth.claude.com`. Send the request with cURL or in your application’s language.
  </CodeGroupItem>

  ```python Python
  import base64
  import hashlib
  import os
  import secrets
  from pathlib import Path
  from urllib.parse import urlencode

  import httpx2  # comes with the Anthropic SDK

  CLIENT_ID = "clid_01ABcDeFgHiJkLmNoPqRsTuV"


  def push_authorization_request(user_profile_id: str) -> dict[str, str]:
      state = secrets.token_urlsafe(32)
      code_verifier = secrets.token_urlsafe(64)
      digest = hashlib.sha256(code_verifier.encode()).digest()
      assertion_file = Path(os.environ["CLIENT_ASSERTION_FILE"])

      response = httpx2.post(
          "https://auth.claude.com/v1/oauth/par",
          json={
              "response_type": "code",
              "client_id": CLIENT_ID,
              "redirect_uri": "https://app.example.com/claude/billing/callback",
              "scope": "billing:attribution",
              "connection_type": "organization_shared",
              "connection_auth_target": "platform",
              "user_profile_id": user_profile_id,
              "state": state,
              "code_challenge": base64.urlsafe_b64encode(digest).rstrip(b"=").decode(),
              "code_challenge_method": "S256",
              "client_assertion_type": "urn:ietf:params:oauth:client-assertion-type:jwt-bearer",
              "client_assertion": assertion_file.read_text().strip(),
          },
          timeout=10,
      )
      if not response.is_success:
          raise RuntimeError(f"Request failed: {response.status_code} {response.text}")

      query = {"client_id": CLIENT_ID, "request_uri": response.json()["request_uri"]}
      return {
          "approval_url": f"https://auth.claude.com/oauth/authorize?{urlencode(query)}",
          "state": state,
          "code_verifier": code_verifier,
      }
  ```

  ```typescript TypeScript
  import { createHash, randomBytes } from "node:crypto";
  import { readFile } from "node:fs/promises";

  const CLIENT_ID = "clid_01ABcDeFgHiJkLmNoPqRsTuV";

  async function pushAuthorizationRequest(userProfileId: string) {
    const state = randomBytes(32).toString("base64url");
    const codeVerifier = randomBytes(64).toString("base64url");
    const jwt = await readFile(process.env.CLIENT_ASSERTION_FILE!, "utf8");

    const response = await fetch("https://auth.claude.com/v1/oauth/par", {
      method: "POST",
      redirect: "error",
      signal: AbortSignal.timeout(10_000),
      headers: { "content-type": "application/json" },
      body: JSON.stringify({
        response_type: "code",
        client_id: CLIENT_ID,
        redirect_uri: "https://app.example.com/claude/billing/callback",
        scope: "billing:attribution",
        connection_type: "organization_shared",
        connection_auth_target: "platform",
        user_profile_id: userProfileId,
        state,
        code_challenge: createHash("sha256").update(codeVerifier).digest("base64url"),
        code_challenge_method: "S256",
        client_assertion_type: "urn:ietf:params:oauth:client-assertion-type:jwt-bearer",
        client_assertion: jwt.trim()
      })
    });
    if (!response.ok) {
      throw new Error(`Request failed: ${response.status} ${await response.text()}`);
    }

    const { request_uri } = (await response.json()) as { request_uri: string };
    const query = new URLSearchParams({ client_id: CLIENT_ID, request_uri });
    return {
      approvalUrl: `https://auth.claude.com/oauth/authorize?${query}`,
      state,
      codeVerifier
    };
  }
  ```

  ```csharp C#
  using System.Buffers.Text;
  using System.Net.Http.Json;
  using System.Security.Cryptography;
  using System.Text;
  using System.Text.Json;

  const string ClientId = "clid_01ABcDeFgHiJkLmNoPqRsTuV";
  using var http = new HttpClient { Timeout = TimeSpan.FromSeconds(10) };

  async Task<(string ApprovalUrl, string State, string CodeVerifier)> PushAuthorizationRequest(
      string userProfileId
  )
  {
      var state = Base64Url.EncodeToString(RandomNumberGenerator.GetBytes(32));
      var codeVerifier = Base64Url.EncodeToString(RandomNumberGenerator.GetBytes(64));
      var digest = SHA256.HashData(Encoding.ASCII.GetBytes(codeVerifier));
      var assertionFile = Environment.GetEnvironmentVariable("CLIENT_ASSERTION_FILE")!;
      var jwt = await File.ReadAllTextAsync(assertionFile);

      using var response = await http.PostAsJsonAsync(
          "https://auth.claude.com/v1/oauth/par",
          new Dictionary<string, string>
          {
              ["response_type"] = "code",
              ["client_id"] = ClientId,
              ["redirect_uri"] = "https://app.example.com/claude/billing/callback",
              ["scope"] = "billing:attribution",
              ["connection_type"] = "organization_shared",
              ["connection_auth_target"] = "platform",
              ["user_profile_id"] = userProfileId,
              ["state"] = state,
              ["code_challenge"] = Base64Url.EncodeToString(digest),
              ["code_challenge_method"] = "S256",
              ["client_assertion_type"] = "urn:ietf:params:oauth:client-assertion-type:jwt-bearer",
              ["client_assertion"] = jwt.Trim(),
          }
      );
      if (!response.IsSuccessStatusCode)
      {
          var details = await response.Content.ReadAsStringAsync();
          throw new HttpRequestException($"Request failed: {(int)response.StatusCode} {details}");
      }

      var result = await response.Content.ReadFromJsonAsync<JsonElement>();
      var requestUri = Uri.EscapeDataString(result.GetProperty("request_uri").GetString()!);
      var query = $"client_id={ClientId}&request_uri={requestUri}";
      return ($"https://auth.claude.com/oauth/authorize?{query}", state, codeVerifier);
  }
  ```

  ```go Go
  import (
  	"bytes"
  	"crypto/rand"
  	"crypto/sha256"
  	"encoding/base64"
  	"encoding/json"
  	"fmt"
  	"io"
  	"net/http"
  	"net/url"
  	"os"
  	"strings"
  	"time"
  )

  const clientID = "clid_01ABcDeFgHiJkLmNoPqRsTuV"

  var httpClient = &http.Client{Timeout: 10 * time.Second}

  type approval struct{ URL, State, CodeVerifier string }

  func pushAuthorizationRequest(userProfileID string) (*approval, error) {
  	state := rand.Text()
  	codeVerifier := rand.Text() + rand.Text() // PKCE needs at least 43 characters
  	digest := sha256.Sum256([]byte(codeVerifier))
  	jwt, err := os.ReadFile(os.Getenv("CLIENT_ASSERTION_FILE"))
  	if err != nil {
  		return nil, err
  	}

  	body, err := json.Marshal(map[string]string{
  		"response_type":          "code",
  		"client_id":              clientID,
  		"redirect_uri":           "https://app.example.com/claude/billing/callback",
  		"scope":                  "billing:attribution",
  		"connection_type":        "organization_shared",
  		"connection_auth_target": "platform",
  		"user_profile_id":        userProfileID,
  		"state":                  state,
  		"code_challenge":         base64.RawURLEncoding.EncodeToString(digest[:]),
  		"code_challenge_method":  "S256",
  		"client_assertion_type":  "urn:ietf:params:oauth:client-assertion-type:jwt-bearer",
  		"client_assertion":       strings.TrimSpace(string(jwt)),
  	})
  	if err != nil {
  		return nil, err
  	}

  	endpoint := "https://auth.claude.com/v1/oauth/par"
  	response, err := httpClient.Post(endpoint, "application/json", bytes.NewReader(body))
  	if err != nil {
  		return nil, err
  	}
  	defer response.Body.Close()
  	if response.StatusCode/100 != 2 {
  		details, _ := io.ReadAll(response.Body)
  		return nil, fmt.Errorf("request failed: %d %s", response.StatusCode, details)
  	}

  	var result struct {
  		RequestURI string `json:"request_uri"`
  	}
  	if err := json.NewDecoder(response.Body).Decode(&result); err != nil {
  		return nil, err
  	}
  	query := url.Values{"client_id": {clientID}, "request_uri": {result.RequestURI}}
  	approvalURL := "https://auth.claude.com/oauth/authorize?" + query.Encode()
  	return &approval{approvalURL, state, codeVerifier}, nil
  }
  ```

  ```java Java
  import module java.base;
  import module java.net.http;
  import com.fasterxml.jackson.databind.ObjectMapper; // Jackson comes with the Anthropic SDK

  static final String CLIENT_ID = "clid_01ABcDeFgHiJkLmNoPqRsTuV";
  static final Base64.Encoder BASE64_URL = Base64.getUrlEncoder().withoutPadding();
  final HttpClient http = HttpClient.newHttpClient();
  final ObjectMapper mapper = new ObjectMapper();

  record Approval(String url, String state, String codeVerifier) {}

  String randomValue(int size) {
      var bytes = new byte[size];
      new SecureRandom().nextBytes(bytes);
      return BASE64_URL.encodeToString(bytes);
  }

  Approval pushAuthorizationRequest(String userProfileId) throws Exception {
      var state = randomValue(32);
      var codeVerifier = randomValue(64);
      var digest = MessageDigest.getInstance("SHA-256")
          .digest(codeVerifier.getBytes(StandardCharsets.US_ASCII));
      var jwt = Files.readString(Path.of(System.getenv("CLIENT_ASSERTION_FILE")));

      var body = mapper.createObjectNode()
          .put("response_type", "code")
          .put("client_id", CLIENT_ID)
          .put("redirect_uri", "https://app.example.com/claude/billing/callback")
          .put("scope", "billing:attribution")
          .put("connection_type", "organization_shared")
          .put("connection_auth_target", "platform")
          .put("user_profile_id", userProfileId)
          .put("state", state)
          .put("code_challenge", BASE64_URL.encodeToString(digest))
          .put("code_challenge_method", "S256")
          .put("client_assertion_type", "urn:ietf:params:oauth:client-assertion-type:jwt-bearer")
          .put("client_assertion", jwt.strip());

      var request = HttpRequest.newBuilder(URI.create("https://auth.claude.com/v1/oauth/par"))
          .header("content-type", "application/json")
          .timeout(Duration.ofSeconds(10))
          .POST(HttpRequest.BodyPublishers.ofString(body.toString()))
          .build();
      var response = http.send(request, HttpResponse.BodyHandlers.ofString());
      if (response.statusCode() / 100 != 2) {
          throw new IOException("Request failed: " + response.statusCode() + " " + response.body());
      }

      var requestUri = mapper.readTree(response.body()).get("request_uri").asText();
      var query = "client_id=%s&request_uri=%s"
          .formatted(CLIENT_ID, URLEncoder.encode(requestUri, StandardCharsets.UTF_8));
      return new Approval("https://auth.claude.com/oauth/authorize?" + query, state, codeVerifier);
  }
  ```

  ```php PHP
  const CLIENT_ID = 'clid_01ABcDeFgHiJkLmNoPqRsTuV';

  function base64Url(string $bytes): string
  {
      return rtrim(strtr(base64_encode($bytes), '+/', '-_'), '=');
  }

  /** @return array{approvalUrl: string, state: string, codeVerifier: string} */
  function pushAuthorizationRequest(string $userProfileId): array
  {
      $state = base64Url(random_bytes(32));
      $codeVerifier = base64Url(random_bytes(64));
      $jwt = file_get_contents((string) getenv('CLIENT_ASSERTION_FILE'))
          ?: throw new \RuntimeException('Cannot read the client assertion file');

      $body = json_encode([
          'response_type' => 'code',
          'client_id' => CLIENT_ID,
          'redirect_uri' => 'https://app.example.com/claude/billing/callback',
          'scope' => 'billing:attribution',
          'connection_type' => 'organization_shared',
          'connection_auth_target' => 'platform',
          'user_profile_id' => $userProfileId,
          'state' => $state,
          'code_challenge' => base64Url(hash('sha256', $codeVerifier, binary: true)),
          'code_challenge_method' => 'S256',
          'client_assertion_type' => 'urn:ietf:params:oauth:client-assertion-type:jwt-bearer',
          'client_assertion' => trim($jwt),
      ], JSON_THROW_ON_ERROR);

      $context = stream_context_create(['http' => [
          'method' => 'POST',
          'header' => 'content-type: application/json',
          'content' => $body,
          'timeout' => 10,
          'ignore_errors' => true, // keep the body of an error response
      ]]);
      $response = file_get_contents('https://auth.claude.com/v1/oauth/par', context: $context);
      $status = http_get_last_response_headers()[0] ?? '';
      if ($response === false || !preg_match('{^HTTP/\S+ 2}', $status)) {
          throw new \RuntimeException("Request failed: {$status} {$response}");
      }

      /** @var array{request_uri: string} $result */
      $result = json_decode($response, associative: true, flags: JSON_THROW_ON_ERROR);
      $query = http_build_query(['client_id' => CLIENT_ID, 'request_uri' => $result['request_uri']]);

      return [
          'approvalUrl' => "https://auth.claude.com/oauth/authorize?{$query}",
          'state' => $state,
          'codeVerifier' => $codeVerifier,
      ];
  }
  ```

  ```ruby Ruby
  require "base64"
  require "digest"
  require "json"
  require "net/http"
  require "securerandom"

  CLIENT_ID = "clid_01ABcDeFgHiJkLmNoPqRsTuV"

  def push_authorization_request(user_profile_id)
    state = SecureRandom.urlsafe_base64(32)
    code_verifier = SecureRandom.urlsafe_base64(64)
    digest = Digest::SHA256.digest(code_verifier)
    jwt = File.read(ENV.fetch("CLIENT_ASSERTION_FILE"))

    body = {
      response_type: "code",
      client_id: CLIENT_ID,
      redirect_uri: "https://app.example.com/claude/billing/callback",
      scope: "billing:attribution",
      connection_type: "organization_shared",
      connection_auth_target: "platform",
      user_profile_id:,
      state:,
      code_challenge: Base64.urlsafe_encode64(digest, padding: false),
      code_challenge_method: "S256",
      client_assertion_type: "urn:ietf:params:oauth:client-assertion-type:jwt-bearer",
      client_assertion: jwt.strip
    }
    response = Net::HTTP.start("auth.claude.com", 443, use_ssl: true, read_timeout: 10) do |http|
      http.post("/v1/oauth/par", body.to_json, "content-type" => "application/json")
    end
    unless response.is_a?(Net::HTTPSuccess)
      raise "Request failed: #{response.code} #{response.body}"
    end

    request_uri = JSON.parse(response.body).fetch("request_uri")
    query = URI.encode_www_form(client_id: CLIENT_ID, request_uri:)
    { approval_url: "https://auth.claude.com/oauth/authorize?#{query}", state:, code_verifier: }
  end
  ```

  ```rust Rust
  // cargo add reqwest --features json
  use std::{env, time::Duration};

  use anyhow::{Context, Result, ensure};
  use base64::prelude::*;
  use reqwest::Url;
  use serde_json::{Value, json};
  use sha2::{Digest, Sha256};
  use tokio::fs;

  const CLIENT_ID: &str = "clid_01ABcDeFgHiJkLmNoPqRsTuV";

  struct AuthorizationRequest {
      approval_url: Url,
      state: String,
      code_verifier: String,
  }

  async fn push_authorization_request(user_profile_id: &str) -> Result<AuthorizationRequest> {
      let state = BASE64_URL_SAFE_NO_PAD.encode(rand::random::<[u8; 32]>());
      let code_verifier = BASE64_URL_SAFE_NO_PAD.encode(rand::random::<[u8; 64]>());
      let assertion = fs::read_to_string(env::var("CLIENT_ASSERTION_FILE")?).await?;

      let request = json!({
          "response_type": "code",
          "client_id": CLIENT_ID,
          "redirect_uri": "https://app.example.com/claude/billing/callback",
          "scope": "billing:attribution",
          "connection_type": "organization_shared",
          "connection_auth_target": "platform",
          "user_profile_id": user_profile_id,
          "state": state,
          "code_challenge": BASE64_URL_SAFE_NO_PAD.encode(Sha256::digest(&code_verifier)),
          "code_challenge_method": "S256",
          "client_assertion_type": "urn:ietf:params:oauth:client-assertion-type:jwt-bearer",
          "client_assertion": assertion.trim(),
      });
      let http = reqwest::Client::builder()
          .redirect(reqwest::redirect::Policy::none())
          .build()?;
      let response = http
          .post("https://auth.claude.com/v1/oauth/par")
          .json(&request)
          .timeout(Duration::from_secs(10))
          .send()
          .await?;
      let status = response.status();
      ensure!(
          status.is_success(),
          "Request failed: {status} {}",
          response.text().await?
      );

      let body: Value = response.json().await?;
      let request_uri = body["request_uri"].as_str().context("no request_uri")?;
      let query = [("client_id", CLIENT_ID), ("request_uri", request_uri)];
      Ok(AuthorizationRequest {
          approval_url: Url::parse_with_params("https://auth.claude.com/oauth/authorize", query)?,
          state,
          code_verifier,
      })
  }
  ```
</CodeGroup>

The pushed authorization request carries your client ID and a client assertion, the customer’s user profile ID, and the scope. It also carries your registered redirect URI, the `state`, and a code challenge made from the verifier. `connection_type` and `connection_auth_target` mark it as a Linked billing request. For each field and its value, see [OAuth endpoints and parameters](https://platform.claude.com/docs/en/manage-claude/oauth-apps/endpoints-and-parameters#authorization-requests).

The scope is `billing:attribution`. To also get a refresh token, ask for `billing:attribution offline_access`, which needs **Offline access** turned on for your app. Whether you need one depends on [how your back end bills](https://platform.claude.com/docs/en/manage-claude/oauth-apps/linked-billing/set-up-your-app#choose-whether-to-get-refresh-tokens). Adding `offline_access` for a customer who is already linked makes a new connection that replaces the earlier one: see [If a customer approves again](https://platform.claude.com/docs/en/manage-claude/oauth-apps/linked-billing/link-and-bill-a-customer#if-a-customer-approves-again).

On the approval page, the customer signs in to Claude if needed, selects the organization to link, and approves. Until your app is live, the person who approves must also set a spend cap for your app: see [Caps while testing](https://platform.claude.com/docs/en/manage-claude/oauth-apps/linked-billing/test-and-publish#caps-while-testing).

### Save the connection and its OAuth tokens

After the customer approves, `auth.claude.com` sends the browser to your redirect URI. Then, do these things in your back end:

1. **Check the callback.** Check that its `state` matches the one you stored, which shows that the same browser came back. Check that its `iss` is `https://identity.anthropic.com/users`, which shows that the callback came from Claude. If either is missing or doesn’t match, stop.
2. **Check for an error.** If the callback carries an `error` parameter instead of a code, no connection was made. For the causes, see [Linked billing errors](https://platform.claude.com/docs/en/manage-claude/oauth-apps/linked-billing/errors#while-linking).
3. **Exchange the code at once.** Send it with the PKCE code verifier, the redirect URI from your pushed authorization request, and a client assertion. The code expires after 5 minutes.
4. **Store what the response returns.** The exchange returns the OAuth tokens only once.

These samples send the code exchange to `auth.claude.com` over HTTP:

<CodeGroup exclude="shell:CLI">
  ```bash cURL
  curl https://auth.claude.com/v1/oauth/token \
    -H "content-type: application/json" \
    -d @- <<'JSON'
  {
    "grant_type": "authorization_code",
    "code": "AUTH_CODE",
    "code_verifier": "ORIGINAL_CODE_VERIFIER",
    "redirect_uri": "https://app.example.com/claude/billing/callback",
    "client_id": "clid_01ABcDeFgHiJkLmNoPqRsTuV",
    "client_assertion_type": "urn:ietf:params:oauth:client-assertion-type:jwt-bearer",
    "client_assertion": "YOUR_CLIENT_ASSERTION_JWT"
  }
  JSON
  ```

  <CodeGroupItem language="CLI">
    The `ant` CLI has no command for `auth.claude.com`. Send the request with cURL or in your application’s language.
  </CodeGroupItem>

  ```python Python
  import os
  import secrets
  from pathlib import Path

  import httpx2  # comes with the Anthropic SDK


  def handle_callback(params: dict[str, str], state: str, code_verifier: str) -> dict:
      if not secrets.compare_digest(params.get("state", "").encode(), state.encode()):
          raise ValueError("state does not match")
      if params.get("iss") != "https://identity.anthropic.com/users":
          raise ValueError("iss does not match")
      if "error" in params:
          raise PermissionError(params["error"])

      assertion_file = Path(os.environ["CLIENT_ASSERTION_FILE"])

      response = httpx2.post(
          "https://auth.claude.com/v1/oauth/token",
          json={
              "grant_type": "authorization_code",
              "code": params["code"],
              "code_verifier": code_verifier,
              "redirect_uri": "https://app.example.com/claude/billing/callback",
              "client_id": "clid_01ABcDeFgHiJkLmNoPqRsTuV",
              "client_assertion_type": "urn:ietf:params:oauth:client-assertion-type:jwt-bearer",
              "client_assertion": assertion_file.read_text().strip(),
          },
          timeout=10,
      )
      if not response.is_success:
          raise RuntimeError(f"Exchange failed: {response.status_code} {response.text}")
      return response.json()  # connection_id and the tokens
  ```

  ```typescript TypeScript
  import { timingSafeEqual } from "node:crypto";
  import { readFile } from "node:fs/promises";

  async function handleCallback(params: URLSearchParams, state: string, codeVerifier: string) {
    const received = new TextEncoder().encode(params.get("state") ?? "");
    const expected = new TextEncoder().encode(state);
    if (received.length !== expected.length || !timingSafeEqual(received, expected)) {
      throw new Error("state does not match");
    }
    if (params.get("iss") !== "https://identity.anthropic.com/users") {
      throw new Error("iss does not match");
    }
    if (params.has("error")) {
      throw new Error(`Linking failed: ${params.get("error")}`);
    }

    const jwt = await readFile(process.env.CLIENT_ASSERTION_FILE!, "utf8");

    const response = await fetch("https://auth.claude.com/v1/oauth/token", {
      method: "POST",
      redirect: "error",
      signal: AbortSignal.timeout(10_000),
      headers: { "content-type": "application/json" },
      body: JSON.stringify({
        grant_type: "authorization_code",
        code: params.get("code"),
        code_verifier: codeVerifier,
        redirect_uri: "https://app.example.com/claude/billing/callback",
        client_id: "clid_01ABcDeFgHiJkLmNoPqRsTuV",
        client_assertion_type: "urn:ietf:params:oauth:client-assertion-type:jwt-bearer",
        client_assertion: jwt.trim()
      })
    });
    if (!response.ok) {
      throw new Error(`Exchange failed: ${response.status} ${await response.text()}`);
    }
    return response.json(); // connection_id and the tokens
  }
  ```

  ```csharp C#
  using System.Net.Http.Json;
  using System.Security.Cryptography;
  using System.Text;
  using System.Text.Json;

  using var http = new HttpClient { Timeout = TimeSpan.FromSeconds(10) };

  async Task<JsonElement> HandleCallback(
      Dictionary<string, string> parameters,
      string state,
      string codeVerifier
  )
  {
      var received = Encoding.UTF8.GetBytes(parameters.GetValueOrDefault("state", ""));
      if (!CryptographicOperations.FixedTimeEquals(received, Encoding.UTF8.GetBytes(state)))
      {
          throw new InvalidOperationException("state does not match");
      }
      if (parameters.GetValueOrDefault("iss") != "https://identity.anthropic.com/users")
      {
          throw new InvalidOperationException("iss does not match");
      }
      if (parameters.TryGetValue("error", out var error))
      {
          throw new InvalidOperationException($"Linking failed: {error}");
      }

      var assertionFile = Environment.GetEnvironmentVariable("CLIENT_ASSERTION_FILE")!;
      var jwt = await File.ReadAllTextAsync(assertionFile);

      using var response = await http.PostAsJsonAsync(
          "https://auth.claude.com/v1/oauth/token",
          new Dictionary<string, string>
          {
              ["grant_type"] = "authorization_code",
              ["code"] = parameters["code"],
              ["code_verifier"] = codeVerifier,
              ["redirect_uri"] = "https://app.example.com/claude/billing/callback",
              ["client_id"] = "clid_01ABcDeFgHiJkLmNoPqRsTuV",
              ["client_assertion_type"] = "urn:ietf:params:oauth:client-assertion-type:jwt-bearer",
              ["client_assertion"] = jwt.Trim(),
          }
      );
      if (!response.IsSuccessStatusCode)
      {
          var details = await response.Content.ReadAsStringAsync();
          throw new HttpRequestException($"Exchange failed: {(int)response.StatusCode} {details}");
      }

      // connection_id and the tokens
      return await response.Content.ReadFromJsonAsync<JsonElement>();
  }
  ```

  ```go Go
  import (
  	"bytes"
  	"crypto/subtle"
  	"encoding/json"
  	"errors"
  	"fmt"
  	"io"
  	"net/http"
  	"net/url"
  	"os"
  	"strings"
  	"time"
  )

  var httpClient = &http.Client{Timeout: 10 * time.Second}

  func handleCallback(params url.Values, state, codeVerifier string) (map[string]any, error) {
  	if subtle.ConstantTimeCompare([]byte(params.Get("state")), []byte(state)) != 1 {
  		return nil, errors.New("state does not match")
  	}
  	if params.Get("iss") != "https://identity.anthropic.com/users" {
  		return nil, errors.New("iss does not match")
  	}
  	if params.Has("error") {
  		return nil, fmt.Errorf("linking failed: %s", params.Get("error"))
  	}

  	jwt, err := os.ReadFile(os.Getenv("CLIENT_ASSERTION_FILE"))
  	if err != nil {
  		return nil, err
  	}

  	body, err := json.Marshal(map[string]string{
  		"grant_type":            "authorization_code",
  		"code":                  params.Get("code"),
  		"code_verifier":         codeVerifier,
  		"redirect_uri":          "https://app.example.com/claude/billing/callback",
  		"client_id":             "clid_01ABcDeFgHiJkLmNoPqRsTuV",
  		"client_assertion_type": "urn:ietf:params:oauth:client-assertion-type:jwt-bearer",
  		"client_assertion":      strings.TrimSpace(string(jwt)),
  	})
  	if err != nil {
  		return nil, err
  	}

  	endpoint := "https://auth.claude.com/v1/oauth/token"
  	response, err := httpClient.Post(endpoint, "application/json", bytes.NewReader(body))
  	if err != nil {
  		return nil, err
  	}
  	defer response.Body.Close()
  	if response.StatusCode/100 != 2 {
  		details, _ := io.ReadAll(response.Body)
  		return nil, fmt.Errorf("exchange failed: %d %s", response.StatusCode, details)
  	}

  	var connection map[string]any // connection_id and the tokens
  	err = json.NewDecoder(response.Body).Decode(&connection)
  	return connection, err
  }
  ```

  ```java Java
  import module java.base;
  import module java.net.http;
  import com.fasterxml.jackson.databind.JsonNode;
  import com.fasterxml.jackson.databind.ObjectMapper; // Jackson comes with the Anthropic SDK

  final HttpClient http = HttpClient.newHttpClient();
  final ObjectMapper mapper = new ObjectMapper();

  JsonNode handleCallback(Map<String, String> params, String state, String codeVerifier)
          throws Exception {
      var received = params.getOrDefault("state", "").getBytes(StandardCharsets.UTF_8);
      if (!MessageDigest.isEqual(received, state.getBytes(StandardCharsets.UTF_8))) {
          throw new IllegalStateException("state does not match");
      }
      if (!"https://identity.anthropic.com/users".equals(params.get("iss"))) {
          throw new IllegalStateException("iss does not match");
      }
      if (params.containsKey("error")) {
          throw new IllegalStateException("Linking failed: " + params.get("error"));
      }

      var jwt = Files.readString(Path.of(System.getenv("CLIENT_ASSERTION_FILE")));

      var body = mapper.createObjectNode()
          .put("grant_type", "authorization_code")
          .put("code", params.get("code"))
          .put("code_verifier", codeVerifier)
          .put("redirect_uri", "https://app.example.com/claude/billing/callback")
          .put("client_id", "clid_01ABcDeFgHiJkLmNoPqRsTuV")
          .put("client_assertion_type", "urn:ietf:params:oauth:client-assertion-type:jwt-bearer")
          .put("client_assertion", jwt.strip());

      var request = HttpRequest.newBuilder(URI.create("https://auth.claude.com/v1/oauth/token"))
          .header("content-type", "application/json")
          .timeout(Duration.ofSeconds(10))
          .POST(HttpRequest.BodyPublishers.ofString(body.toString()))
          .build();
      var response = http.send(request, HttpResponse.BodyHandlers.ofString());
      if (response.statusCode() / 100 != 2) {
          throw new IOException("Exchange failed: " + response.statusCode() + " " + response.body());
      }
      return mapper.readTree(response.body()); // connection_id and the tokens
  }
  ```

  ```php PHP
  /** @param array<string, string> $params */
  function handleCallback(array $params, string $state, string $codeVerifier): mixed
  {
      if (!hash_equals($state, $params['state'] ?? '')) {
          throw new \RuntimeException('state does not match');
      }
      if (($params['iss'] ?? '') !== 'https://identity.anthropic.com/users') {
          throw new \RuntimeException('iss does not match');
      }
      if (isset($params['error'])) {
          throw new \RuntimeException("Linking failed: {$params['error']}");
      }

      $jwt = file_get_contents((string) getenv('CLIENT_ASSERTION_FILE'))
          ?: throw new \RuntimeException('Cannot read the client assertion file');

      $body = json_encode([
          'grant_type' => 'authorization_code',
          'code' => $params['code'],
          'code_verifier' => $codeVerifier,
          'redirect_uri' => 'https://app.example.com/claude/billing/callback',
          'client_id' => 'clid_01ABcDeFgHiJkLmNoPqRsTuV',
          'client_assertion_type' => 'urn:ietf:params:oauth:client-assertion-type:jwt-bearer',
          'client_assertion' => trim($jwt),
      ], JSON_THROW_ON_ERROR);

      $context = stream_context_create(['http' => [
          'method' => 'POST',
          'header' => 'content-type: application/json',
          'content' => $body,
          'timeout' => 10,
          'ignore_errors' => true, // keep the body of an error response
      ]]);
      $response = file_get_contents('https://auth.claude.com/v1/oauth/token', context: $context);
      $status = http_get_last_response_headers()[0] ?? '';
      if ($response === false || !preg_match('{^HTTP/\S+ 2}', $status)) {
          throw new \RuntimeException("Exchange failed: {$status} {$response}");
      }

      // connection_id and the tokens
      return json_decode($response, associative: true, flags: JSON_THROW_ON_ERROR);
  }
  ```

  ```ruby Ruby
  require "json"
  require "net/http"
  require "openssl"

  def handle_callback(params, state, code_verifier)
    raise "state does not match" unless OpenSSL.secure_compare(params["state"].to_s, state)
    raise "iss does not match" unless params["iss"] == "https://identity.anthropic.com/users"
    raise "Linking failed: #{params["error"]}" if params.key?("error")

    jwt = File.read(ENV.fetch("CLIENT_ASSERTION_FILE"))

    body = {
      grant_type: "authorization_code",
      code: params.fetch("code"),
      code_verifier:,
      redirect_uri: "https://app.example.com/claude/billing/callback",
      client_id: "clid_01ABcDeFgHiJkLmNoPqRsTuV",
      client_assertion_type: "urn:ietf:params:oauth:client-assertion-type:jwt-bearer",
      client_assertion: jwt.strip
    }
    response = Net::HTTP.start("auth.claude.com", 443, use_ssl: true, read_timeout: 10) do |http|
      http.post("/v1/oauth/token", body.to_json, "content-type" => "application/json")
    end
    unless response.is_a?(Net::HTTPSuccess)
      raise "Exchange failed: #{response.code} #{response.body}"
    end

    JSON.parse(response.body) # connection_id and the tokens
  end
  ```

  ```rust Rust
  // cargo add reqwest --features json
  use std::{collections::HashMap, env, time::Duration};

  use anyhow::{Context, Result, bail, ensure};
  use serde_json::{Value, json};
  use subtle::ConstantTimeEq;
  use tokio::fs;

  async fn handle_callback(
      params: &HashMap<String, String>,
      state: &str,
      code_verifier: &str,
  ) -> Result<Value> {
      let param = |name| params.get(name).with_context(|| format!("no {name}"));
      ensure!(
          bool::from(param("state")?.as_bytes().ct_eq(state.as_bytes())),
          "state does not match"
      );
      ensure!(
          param("iss")? == "https://identity.anthropic.com/users",
          "iss does not match"
      );
      if let Some(error) = params.get("error") {
          bail!("{error}");
      }

      let assertion = fs::read_to_string(env::var("CLIENT_ASSERTION_FILE")?).await?;

      let request = json!({
          "grant_type": "authorization_code",
          "code": param("code")?,
          "code_verifier": code_verifier,
          "redirect_uri": "https://app.example.com/claude/billing/callback",
          "client_id": "clid_01ABcDeFgHiJkLmNoPqRsTuV",
          "client_assertion_type": "urn:ietf:params:oauth:client-assertion-type:jwt-bearer",
          "client_assertion": assertion.trim(),
      });
      let http = reqwest::Client::builder()
          .redirect(reqwest::redirect::Policy::none())
          .build()?;
      let response = http
          .post("https://auth.claude.com/v1/oauth/token")
          .json(&request)
          .timeout(Duration::from_secs(10))
          .send()
          .await?;
      let status = response.status();
      ensure!(
          status.is_success(),
          "Exchange failed: {status} {}",
          response.text().await?
      );
      Ok(response.json().await?) // connection_id and the tokens
  }
  ```
</CodeGroup>

The response holds these values:

| Value | What it is | What to do with it |
| ----- | ----- | ----- |
| `connection_id` | The connection’s ID | Store it with the customer’s record, to end the connection from your back end later |
| `access_token` | The customer’s own token, separate from your service account’s: it can bill only this customer, for up to 1 hour | Store it as a secret |
| `refresh_token` | A token that gets new access tokens, if you asked for `offline_access` | Store it as a secret |

The response doesn’t say which organization the customer linked.

The requests on this page bill as your service account, so they don’t need the OAuth tokens. Store them anyway: you need them to [use a separate credential for each customer](https://platform.claude.com/docs/en/manage-claude/oauth-apps/linked-billing/credential-for-each-customer). If you asked for a refresh token, you can’t get it again unless you unlink the customer and they link again.

If the exchange fails, what you do depends on how:

* **The exchange returns `unauthorized_client`:** Usually, your app has no operator service account or default workspace, or the workspace is archived. See [how to fix `unauthorized_client`](https://platform.claude.com/docs/en/manage-claude/oauth-apps/linked-billing/errors#code-exchange-unauthorized-client).
* **The exchange returns `invalid_grant`:** The redirect URI or the verifier was wrong, or the code expired or was already used. A wrong redirect URI or verifier uses up the code, so the customer has to approve again. For a customer who is already linked, see [If a customer approves again](https://platform.claude.com/docs/en/manage-claude/oauth-apps/linked-billing/link-and-bill-a-customer#if-a-customer-approves-again).
* **The exchange timed out:** [Send the same code once more](https://platform.claude.com/docs/en/manage-claude/oauth-apps/linked-billing/link-and-bill-a-customer#if-the-code-exchange-times-out).

## Bill a request

Send every request for this customer as your operator service account, and put the customer’s user profile ID in the `anthropic-user-profile-id` header. The SDK sends that header for you from its user profile parameter. The header makes the request count in that profile’s usage, whoever pays. Then, choose on each request whether the customer or you pays. An organization that Anthropic has [limited to billing customers](https://platform.claude.com/docs/en/manage-claude/oauth-apps/linked-billing#limited-to-billing-customers) must bill the customer.

### Your customer pays

To bill a request to the customer, name the profile that holds their connection in that header, and also send:

* [`billing_policy`](https://platform.claude.com/docs/en/api/beta/messages/create) in the request body, set to `{"type": "billing_policy", "bill_to": "user_profile"}`
* the `user-profiles-billing-2026-10-01` beta header

<Warning>
  If a request names another linked customer’s profile, Anthropic bills that customer’s organization, and no error tells you.
</Warning>

Check each request’s profile ID. Your test customer pays real money for these requests, as any customer would.

<CodeGroup>
  ```bash cURL
  curl https://api.anthropic.com/v1/messages \
    -H "authorization: Bearer $ANTHROPIC_AUTH_TOKEN" \
    -H "anthropic-version: 2026-10-21" \
    -H "anthropic-beta: user-profiles-billing-2026-10-01" \
    -H "anthropic-user-profile-id: uprof_01HV9Z" \
    -H "content-type: application/json" \
    -d '{
      "model": "claude-opus-5-6",
      "max_tokens": 1024,
      "messages": [{"role": "user", "content": "Hello, Claude"}],
      "billing_policy": {"type": "billing_policy", "bill_to": "user_profile"}
    }'
  ```

  ```bash CLI
  ant beta:messages create \
    --beta user-profiles-billing-2026-10-01 \
    --user-profile-id uprof_01HV9Z \
    --model claude-opus-5-6 \
    --max-tokens 1024 \
    --message '{role: user, content: "Hello, Claude"}' \
    --billing-policy '{type: billing_policy, bill_to: user_profile}'
  ```

  ```python Python
  client = anthropic.Anthropic()

  message = client.beta.messages.create(
      model="claude-opus-5-6",
      max_tokens=1024,
      messages=[{"role": "user", "content": "Hello, Claude"}],
      betas=["user-profiles-billing-2026-10-01"],
      user_profile_id="uprof_01HV9Z",
      billing_policy={"type": "billing_policy", "bill_to": "user_profile"},
  )

  for block in message.content:
      if block.type == "text":
          print(block.text)
  ```

  ```typescript TypeScript
  const client = new Anthropic();

  const message = await client.beta.messages.create({
    model: "claude-opus-5-6",
    max_tokens: 1024,
    messages: [{ role: "user", content: "Hello, Claude" }],
    betas: ["user-profiles-billing-2026-10-01"],
    user_profile_id: "uprof_01HV9Z",
    billing_policy: { type: "billing_policy", bill_to: "user_profile" }
  });

  for (const block of message.content) {
    if (block.type === "text") {
      console.log(block.text);
    }
  }
  ```

  ```csharp C#
  using Anthropic.Models.Beta.Messages;
  using Model = Anthropic.Models.Messages.Model;

  AnthropicClient client = new();

  var message = await client.Beta.Messages.Create(
      new MessageCreateParams
      {
          Model = Model.ClaudeOpus5_6,
          MaxTokens = 1024,
          Messages = [new BetaUserMessageParam { Content = "Hello, Claude" }],
          Betas = ["user-profiles-billing-2026-10-01"],
          UserProfileID = "uprof_01HV9Z",
          BillingPolicy = new() { BillTo = BetaBillTo.UserProfile },
      }
  );

  foreach (var block in message.Content)
  {
      if (block.TryPickText(out var textBlock))
      {
          Console.WriteLine(textBlock.Text);
      }
  }
  ```

  ```go Go
  client := anthropic.NewClient()

  message, err := client.Beta.Messages.New(context.Background(), anthropic.BetaMessageNewParams{
  	Model:     anthropic.ModelClaudeOpus5_6,
  	MaxTokens: 1024,
  	Messages: []anthropic.BetaMessageParam{
  		anthropic.NewBetaUserMessage(anthropic.NewBetaTextBlock("Hello, Claude")),
  	},
  	Betas:         []anthropic.AnthropicBeta{"user-profiles-billing-2026-10-01"},
  	UserProfileID: anthropic.String("uprof_01HV9Z"),
  	BillingPolicy: anthropic.BetaBillingPolicyParam{BillTo: anthropic.BetaBillToUserProfile},
  })
  if err != nil {
  	log.Fatal(err)
  }

  for _, block := range message.Content {
  	if textBlock, ok := block.AsAny().(anthropic.BetaTextBlock); ok {
  		fmt.Println(textBlock.Text)
  	}
  }
  ```

  ```java Java
  import com.anthropic.models.beta.messages.BetaBillTo;
  import com.anthropic.models.beta.messages.BetaBillingPolicy;
  import com.anthropic.models.beta.messages.MessageCreateParams;
  import com.anthropic.models.messages.Model;

  void main() {
      AnthropicClient client = AnthropicOkHttpClient.fromEnv();

      var params = MessageCreateParams.builder()
          .model(Model.CLAUDE_OPUS_5_6)
          .maxTokens(1024)
          .addUserMessage("Hello, Claude")
          .addBeta("user-profiles-billing-2026-10-01")
          .userProfileId("uprof_01HV9Z")
          .billingPolicy(BetaBillingPolicy.builder()
              .billTo(BetaBillTo.USER_PROFILE)
              .build())
          .build();
      var message = client.beta().messages().create(params);

      for (var block : message.content()) {
          block.text().ifPresent(textBlock -> IO.println(textBlock.text()));
      }
  }
  ```

  ```php PHP
  use Anthropic\Beta\Messages\BetaBillingPolicy;
  use Anthropic\Beta\Messages\BetaBillTo;
  use Anthropic\Beta\Messages\BetaTextBlock;
  use Anthropic\Messages\Model;

  $client = new Client();

  $message = $client->beta->messages->create(
      maxTokens: 1024,
      messages: [['role' => 'user', 'content' => 'Hello, Claude']],
      model: Model::CLAUDE_OPUS_5_6,
      betas: ['user-profiles-billing-2026-10-01'],
      userProfileID: 'uprof_01HV9Z',
      billingPolicy: BetaBillingPolicy::with(billTo: BetaBillTo::USER_PROFILE),
  );

  foreach ($message->content as $block) {
      if ($block instanceof BetaTextBlock) {
          echo $block->text, PHP_EOL;
      }
  }
  ```

  ```ruby Ruby
  client = Anthropic::Client.new

  message = client.beta.messages.create(
    model: Anthropic::Model::CLAUDE_OPUS_5_6,
    max_tokens: 1024,
    messages: [{ role: "user", content: "Hello, Claude" }],
    betas: ["user-profiles-billing-2026-10-01"],
    user_profile_id: "uprof_01HV9Z",
    billing_policy: { type: :billing_policy, bill_to: :user_profile }
  )

  message.content.each do |block|
    puts(block.text) if block.is_a?(Anthropic::Beta::BetaTextBlock)
  end
  ```

  ```rust Rust
  use anthropic::{
      Client,
      types::{
          beta::{
              AnthropicBeta,
              messages::{BetaBillTo, BetaBillingPolicy, BetaMessageParam, MessageCreateParams},
          },
          messages::Model,
      },
  };

  #[tokio::main]
  async fn main() -> anthropic::Result<()> {
      let client = Client::from_env()?;

      let question = BetaMessageParam::user("Hello, Claude");
      let params = MessageCreateParams::builder()
          .model(Model::ClaudeOpus5_6)
          .max_tokens(1024)
          .messages([question])
          .add_beta(AnthropicBeta::UserProfilesBilling2026_10_01)
          .user_profile_id("uprof_01HV9Z")
          .billing_policy(BetaBillingPolicy::new().bill_to(BetaBillTo::UserProfile))
          .build();
      let message = client.beta().messages().create(params).await?;
      println!("{}", message.text());
      Ok(())
  }
  ```
</CodeGroup>

The Claude API either bills the customer or refuses the request. It never bills you instead. On `/v1/messages`, a refused request carries its code in `error.details.error_code`. It can have these causes:

* **A new connection:** A new connection can take about 10 seconds to work after the code exchange. If your first request is refused with `user_profile_billing_not_authorized` within those 10 seconds, send it again after they pass. If it’s still refused, see [how to fix `user_profile_billing_not_authorized`](https://platform.claude.com/docs/en/manage-claude/oauth-apps/linked-billing/errors#user-profile-billing-not-authorized).
* **A customer who can’t be billed:** `user_profile_not_billable` can mean that the customer’s organization can’t be billed, for example because it has no billing set up. See [how to fix `user_profile_not_billable`](https://platform.claude.com/docs/en/manage-claude/oauth-apps/linked-billing/errors#user-profile-not-billable).
* **A spend limit or no credit:** Requests are refused with `linked_organization_spend_limit_reached` when the customer’s spend through your app reaches their cap or their organization reaches its own monthly spend limit. The same happens when no credit on their account can pay.
* **Anything else:** See [Linked billing errors while billing](https://platform.claude.com/docs/en/manage-claude/oauth-apps/linked-billing/errors#while-billing).

### You pay

To pay for a request yourself, keep sending the customer’s user profile ID in the header. Then, either leave `billing_policy` out or set its `bill_to` to `"self"`.

If Anthropic has [limited your organization to billing customers](https://platform.claude.com/docs/en/manage-claude/oauth-apps/linked-billing#limited-to-billing-customers), the Claude API refuses these requests with [`linked_billing_required`](https://platform.claude.com/docs/en/manage-claude/oauth-apps/linked-billing/errors#linked-billing-required).

Without `billing_policy`, the beta header is optional:

<CodeGroup>
  ```bash cURL
  curl https://api.anthropic.com/v1/messages \
    -H "authorization: Bearer $ANTHROPIC_AUTH_TOKEN" \
    -H "anthropic-version: 2026-10-21" \
    -H "anthropic-user-profile-id: uprof_01HV9Z" \
    -H "content-type: application/json" \
    -d '{
      "model": "claude-opus-5-6",
      "max_tokens": 1024,
      "messages": [{"role": "user", "content": "Hello, Claude"}]
    }'
  ```

  ```bash CLI
  ant messages create \
    --user-profile-id uprof_01HV9Z \
    --model claude-opus-5-6 \
    --max-tokens 1024 \
    --message '{role: user, content: "Hello, Claude"}'
  ```

  ```python Python
  client = anthropic.Anthropic()

  message = client.messages.create(
      model="claude-opus-5-6",
      max_tokens=1024,
      messages=[{"role": "user", "content": "Hello, Claude"}],
      user_profile_id="uprof_01HV9Z",
  )

  for block in message.content:
      if block.type == "text":
          print(block.text)
  ```

  ```typescript TypeScript
  const client = new Anthropic();

  const message = await client.messages.create({
    model: "claude-opus-5-6",
    max_tokens: 1024,
    messages: [{ role: "user", content: "Hello, Claude" }],
    user_profile_id: "uprof_01HV9Z"
  });

  for (const block of message.content) {
    if (block.type === "text") {
      console.log(block.text);
    }
  }
  ```

  ```csharp C#
  using Anthropic.Models.Messages;

  AnthropicClient client = new();

  var message = await client.Messages.Create(
      new MessageCreateParams
      {
          Model = Model.ClaudeOpus5_6,
          MaxTokens = 1024,
          Messages = [new UserMessageParam { Content = "Hello, Claude" }],
          UserProfileID = "uprof_01HV9Z",
      }
  );

  foreach (var block in message.Content)
  {
      if (block.TryPickText(out var textBlock))
      {
          Console.WriteLine(textBlock.Text);
      }
  }
  ```

  ```go Go
  client := anthropic.NewClient()

  message, err := client.Messages.New(context.Background(), anthropic.MessageNewParams{
  	Model:     anthropic.ModelClaudeOpus5_6,
  	MaxTokens: 1024,
  	Messages: []anthropic.MessageParam{
  		anthropic.NewUserMessage(anthropic.NewTextBlock("Hello, Claude")),
  	},
  	UserProfileID: anthropic.String("uprof_01HV9Z"),
  })
  if err != nil {
  	log.Fatal(err)
  }

  for _, block := range message.Content {
  	if textBlock, ok := block.AsAny().(anthropic.TextBlock); ok {
  		fmt.Println(textBlock.Text)
  	}
  }
  ```

  ```java Java
  import com.anthropic.models.messages.MessageCreateParams;
  import com.anthropic.models.messages.Model;

  void main() {
      AnthropicClient client = AnthropicOkHttpClient.fromEnv();

      var params = MessageCreateParams.builder()
          .model(Model.CLAUDE_OPUS_5_6)
          .maxTokens(1024)
          .addUserMessage("Hello, Claude")
          .userProfileId("uprof_01HV9Z")
          .build();
      var message = client.messages().create(params);

      for (var block : message.content()) {
          block.text().ifPresent(textBlock -> IO.println(textBlock.text()));
      }
  }
  ```

  ```php PHP
  use Anthropic\Messages\Model;
  use Anthropic\Messages\TextBlock;

  $client = new Client();

  $message = $client->messages->create(
      maxTokens: 1024,
      messages: [['role' => 'user', 'content' => 'Hello, Claude']],
      model: Model::CLAUDE_OPUS_5_6,
      userProfileID: 'uprof_01HV9Z',
  );

  foreach ($message->content as $block) {
      if ($block instanceof TextBlock) {
          echo $block->text, PHP_EOL;
      }
  }
  ```

  ```ruby Ruby
  client = Anthropic::Client.new

  message = client.messages.create(
    model: Anthropic::Model::CLAUDE_OPUS_5_6,
    max_tokens: 1024,
    messages: [{ role: "user", content: "Hello, Claude" }],
    user_profile_id: "uprof_01HV9Z"
  )

  message.content.each do |block|
    puts(block.text) if block.is_a?(Anthropic::Models::TextBlock)
  end
  ```

  ```rust Rust
  use anthropic::{
      Client,
      types::messages::{MessageCreateParams, MessageParam, Model},
  };

  #[tokio::main]
  async fn main() -> anthropic::Result<()> {
      let client = Client::from_env()?;

      let question = MessageParam::user("Hello, Claude");
      let params = MessageCreateParams::builder()
          .model(Model::ClaudeOpus5_6)
          .max_tokens(1024)
          .messages([question])
          .user_profile_id("uprof_01HV9Z")
          .build();
      let message = client.messages().create(params).await?;
      println!("{}", message.text());
      Ok(())
  }
  ```
</CodeGroup>

With `bill_to` set to `"self"`, the request needs the beta header:

<CodeGroup>
  ```bash cURL
  curl https://api.anthropic.com/v1/messages \
    -H "authorization: Bearer $ANTHROPIC_AUTH_TOKEN" \
    -H "anthropic-version: 2026-10-21" \
    -H "anthropic-beta: user-profiles-billing-2026-10-01" \
    -H "anthropic-user-profile-id: uprof_01HV9Z" \
    -H "content-type: application/json" \
    -d '{
      "model": "claude-opus-5-6",
      "max_tokens": 1024,
      "messages": [{"role": "user", "content": "Hello, Claude"}],
      "billing_policy": {"type": "billing_policy", "bill_to": "self"}
    }'
  ```

  ```bash CLI
  ant beta:messages create \
    --beta user-profiles-billing-2026-10-01 \
    --user-profile-id uprof_01HV9Z \
    --model claude-opus-5-6 \
    --max-tokens 1024 \
    --message '{role: user, content: "Hello, Claude"}' \
    --billing-policy '{type: billing_policy, bill_to: self}'
  ```

  ```python Python
  client = anthropic.Anthropic()

  message = client.beta.messages.create(
      model="claude-opus-5-6",
      max_tokens=1024,
      messages=[{"role": "user", "content": "Hello, Claude"}],
      betas=["user-profiles-billing-2026-10-01"],
      user_profile_id="uprof_01HV9Z",
      billing_policy={"type": "billing_policy", "bill_to": "self"},
  )

  for block in message.content:
      if block.type == "text":
          print(block.text)
  ```

  ```typescript TypeScript
  const client = new Anthropic();

  const message = await client.beta.messages.create({
    model: "claude-opus-5-6",
    max_tokens: 1024,
    messages: [{ role: "user", content: "Hello, Claude" }],
    betas: ["user-profiles-billing-2026-10-01"],
    user_profile_id: "uprof_01HV9Z",
    billing_policy: { type: "billing_policy", bill_to: "self" }
  });

  for (const block of message.content) {
    if (block.type === "text") {
      console.log(block.text);
    }
  }
  ```

  ```csharp C#
  using Anthropic.Models.Beta.Messages;
  using Model = Anthropic.Models.Messages.Model;

  AnthropicClient client = new();

  var message = await client.Beta.Messages.Create(
      new MessageCreateParams
      {
          Model = Model.ClaudeOpus5_6,
          MaxTokens = 1024,
          Messages = [new BetaUserMessageParam { Content = "Hello, Claude" }],
          Betas = ["user-profiles-billing-2026-10-01"],
          UserProfileID = "uprof_01HV9Z",
          BillingPolicy = new() { BillTo = BetaBillTo.Self },
      }
  );

  foreach (var block in message.Content)
  {
      if (block.TryPickText(out var textBlock))
      {
          Console.WriteLine(textBlock.Text);
      }
  }
  ```

  ```go Go
  client := anthropic.NewClient()

  message, err := client.Beta.Messages.New(context.Background(), anthropic.BetaMessageNewParams{
  	Model:     anthropic.ModelClaudeOpus5_6,
  	MaxTokens: 1024,
  	Messages: []anthropic.BetaMessageParam{
  		anthropic.NewBetaUserMessage(anthropic.NewBetaTextBlock("Hello, Claude")),
  	},
  	Betas:         []anthropic.AnthropicBeta{"user-profiles-billing-2026-10-01"},
  	UserProfileID: anthropic.String("uprof_01HV9Z"),
  	BillingPolicy: anthropic.BetaBillingPolicyParam{BillTo: anthropic.BetaBillToSelf},
  })
  if err != nil {
  	log.Fatal(err)
  }

  for _, block := range message.Content {
  	if textBlock, ok := block.AsAny().(anthropic.BetaTextBlock); ok {
  		fmt.Println(textBlock.Text)
  	}
  }
  ```

  ```java Java
  import com.anthropic.models.beta.messages.BetaBillTo;
  import com.anthropic.models.beta.messages.BetaBillingPolicy;
  import com.anthropic.models.beta.messages.MessageCreateParams;
  import com.anthropic.models.messages.Model;

  void main() {
      AnthropicClient client = AnthropicOkHttpClient.fromEnv();

      var params = MessageCreateParams.builder()
          .model(Model.CLAUDE_OPUS_5_6)
          .maxTokens(1024)
          .addUserMessage("Hello, Claude")
          .addBeta("user-profiles-billing-2026-10-01")
          .userProfileId("uprof_01HV9Z")
          .billingPolicy(BetaBillingPolicy.builder()
              .billTo(BetaBillTo.SELF)
              .build())
          .build();
      var message = client.beta().messages().create(params);

      for (var block : message.content()) {
          block.text().ifPresent(textBlock -> IO.println(textBlock.text()));
      }
  }
  ```

  ```php PHP
  use Anthropic\Beta\Messages\BetaBillingPolicy;
  use Anthropic\Beta\Messages\BetaBillTo;
  use Anthropic\Beta\Messages\BetaTextBlock;
  use Anthropic\Messages\Model;

  $client = new Client();

  $message = $client->beta->messages->create(
      maxTokens: 1024,
      messages: [['role' => 'user', 'content' => 'Hello, Claude']],
      model: Model::CLAUDE_OPUS_5_6,
      betas: ['user-profiles-billing-2026-10-01'],
      userProfileID: 'uprof_01HV9Z',
      billingPolicy: BetaBillingPolicy::with(billTo: BetaBillTo::SELF),
  );

  foreach ($message->content as $block) {
      if ($block instanceof BetaTextBlock) {
          echo $block->text, PHP_EOL;
      }
  }
  ```

  ```ruby Ruby
  client = Anthropic::Client.new

  message = client.beta.messages.create(
    model: Anthropic::Model::CLAUDE_OPUS_5_6,
    max_tokens: 1024,
    messages: [{ role: "user", content: "Hello, Claude" }],
    betas: ["user-profiles-billing-2026-10-01"],
    user_profile_id: "uprof_01HV9Z",
    billing_policy: { type: :billing_policy, bill_to: :self }
  )

  message.content.each do |block|
    puts(block.text) if block.is_a?(Anthropic::Beta::BetaTextBlock)
  end
  ```

  ```rust Rust
  use anthropic::{
      Client,
      types::{
          beta::{
              AnthropicBeta,
              messages::{BetaBillTo, BetaBillingPolicy, BetaMessageParam, MessageCreateParams},
          },
          messages::Model,
      },
  };

  #[tokio::main]
  async fn main() -> anthropic::Result<()> {
      let client = Client::from_env()?;

      let question = BetaMessageParam::user("Hello, Claude");
      let params = MessageCreateParams::builder()
          .model(Model::ClaudeOpus5_6)
          .max_tokens(1024)
          .messages([question])
          .add_beta(AnthropicBeta::UserProfilesBilling2026_10_01)
          .user_profile_id("uprof_01HV9Z")
          .billing_policy(BetaBillingPolicy::new().bill_to(BetaBillTo::Self_))
          .build();
      let message = client.beta().messages().create(params).await?;
      println!("{}", message.text());
      Ok(())
  }
  ```
</CodeGroup>

## Check the result

First, check in the Claude Console that the customer is linked:

* Your User profiles page displays the customer’s profile as **Linked**. Only members with the Admin role see this status.
* Your app’s **Overview** tab lists the customer under **Linked customers**, with the connection ID that you stored.

Then, check the bill in the Console, because a billed request that succeeds returns a normal response that doesn’t say who paid. The test customer’s [Linked platforms](https://platform.claude.com/keys/linked-platforms) page is open to members of that organization with the Admin or Billing role.

| Where | What it displays | How soon |
| ----- | ----- | ----- |
| The test customer’s [Linked platforms](https://platform.claude.com/keys/linked-platforms) page | Your app’s spend this month, against the cap | Within about a minute |
| The test customer’s Linked platforms page | Your app’s cost and usage this month | Every few hours |
| Your [User profiles](https://platform.claude.com/customers/user-profiles) page | **Requests** and **Tokens** count the request. **Your spend** doesn’t. | About once an hour, though a request can take a few hours to appear |

When the test works, [publish your app](https://platform.claude.com/docs/en/manage-claude/oauth-apps/linked-billing/test-and-publish#publish-the-app) so that your customers can link it.

## What to tell your customers

Before real customers link, tell them these things in your product:

* **Who can approve:** A person with the Admin or Billing role in their Claude organization.
* **Which account in your product they’re linking:** Show it beside the button.
* **Which Claude account they’re using:** Ask them to check the account that the approval page displays.
* **That they’re linked:** After the code exchange, say that the customer is linked, not that billing is active. A customer’s organization can link before Anthropic can bill it, for example before it has billing set up.
* **What you bill them for:** Only the Claude usage that they and their users cause in your product. For the full rule, see [What you may bill](https://platform.claude.com/docs/en/manage-claude/oauth-apps/linked-billing#what-you-may-bill).

## Rules and special cases

These sections give the rules behind the earlier steps and what to do in particular cases.

### If your federation rule and client authentication expect different audiences

Your back end sends a JWT from your identity provider in two places:

* **To federation, for the Claude API:** The JWT must have your federation rule’s audience. A rule that leaves its audience blank expects `https://api.anthropic.com`.
* **To `auth.claude.com`, as the client assertion:** The JWT must have exactly one audience, your app’s **Expected audience**, from its **Client authentication** tab.

With a rule that leaves its audience blank, the two usually differ, so get a JWT for each audience from your identity provider. The SDK and CLI read the federation JWT from the file that `ANTHROPIC_IDENTITY_TOKEN_FILE` names. The client assertion goes in the file that `CLIENT_ASSERTION_FILE` names.

### If the code exchange times out

A code works once, but a retry after a timeout is safe. If the first try never reached `auth.claude.com`, a retry within the code’s 5 minutes succeeds. If it got through, the retry returns `invalid_grant` and changes nothing. In that case, [check whether the customer is linked](https://platform.claude.com/docs/en/manage-claude/oauth-apps/linked-billing/manage-customers#check-a-links-status):

* **Not linked:** Start again from the pushed authorization request.
* **Linked:** You don’t have the connection ID or OAuth tokens that the lost response held. If you asked for `billing:attribution` alone, send the customer to approve again with the same scope. That returns the same connection ID and a new access token. If you also asked for `offline_access`, follow [Link a customer again](https://platform.claude.com/docs/en/manage-claude/oauth-apps/linked-billing/manage-customers#link-a-customer-again).

### If you have a profile for each person

You might already have a user profile for each person who uses your product, and several of them might work for one customer. Only one profile can link each organization, so Anthropic recommends that you create one more profile for the customer’s organization and link that one. Then, the profile ID that you send depends on who pays:

* **Requests that the customer pays for:** Send the ID of the customer’s profile. To also tell Anthropic which person a request comes from, send an opaque ID for the person in `metadata.user_id`, never a name, email address, or phone number. See [Identify one person within a company](https://platform.claude.com/docs/en/manage-claude/user-profiles#identify-individual-users-within-a-company).
* **Requests that you pay for:** You can keep sending the person’s own profile ID.

### If you resell API access

If your organization resells API access, also send `"access_type": "passthrough"` when you create the customer’s profile. The samples leave `access_type` out, which creates an `application` profile. For the two types, see [Decide who gets a profile](https://platform.claude.com/docs/en/manage-claude/user-profiles#decide-who-gets-a-profile).

### If a customer approves again

A customer approves again when you send them to approve for a profile that already has a connection. What the code exchange does depends on the connection’s scopes and the scopes of the new approval:

| The customer approves | What the code exchange does | What you do |
| ----- | ----- | ----- |
| `billing:attribution` again | Returns the same connection ID and a new access token | Store the new access token |
| `billing:attribution offline_access` again | Returns `invalid_grant`, and the connection stays as it was | To get new OAuth tokens, [unlink the customer and have them link again](https://platform.claude.com/docs/en/manage-claude/oauth-apps/linked-billing/manage-customers#link-a-customer-again) |
| Other scopes, such as `offline_access` added to `billing:attribution` | Ends the earlier connection and its OAuth tokens and makes a new one with a new ID | Store the new connection ID and OAuth tokens |

If the exchange for a change of scopes fails with a 5xx response, the earlier connection might have ended already. Requests that you bill to the customer are refused until a new exchange succeeds. To recover:

1. Send the customer to approve again with the new scopes.
2. If that exchange returns `invalid_grant`, [unlink the customer and have them link again](https://platform.claude.com/docs/en/manage-claude/oauth-apps/linked-billing/manage-customers#link-a-customer-again).

### For agents

* If the pushed authorization request fails, don’t redirect the browser.
* When you send a request with `bill_to: "user_profile"`, record it in your own logs: no response says who paid.

## Next steps

<CardGroup cols={1}>
  <Card title="What your customers see" icon="browser" href="https://platform.claude.com/docs/en/manage-claude/oauth-apps/linked-billing/what-your-customers-see">
    The approval page, spend caps, and emails that your customers see, so that you can support them
  </Card>
</CardGroup>