---
title: Linked billing
url: https://platform.claude.com/docs/en/manage-claude/oauth-apps/linked-billing
description: Learn who pays, which customers are eligible, and whose terms apply so that you can decide whether Linked billing fits your business.
featureMetadata:
  status: beta
  betaHeader: user-profiles-billing-2026-10-01
  supportedModels:
    - claude-fable-5-2
    - claude-mythos-5-2
    - claude-fable-5-1
    - claude-mythos-5-1
    - claude-fable-5
    - claude-mythos-5
    - claude-mythos-preview
    - claude-opus-5-6
    - claude-opus-5-5
    - claude-opus-5
    - claude-sonnet-5-6
    - claude-sonnet-5-5
    - claude-sonnet-5
    - claude-haiku-5-5
    - claude-haiku-4-5-20251001
    - claude-opus-4-8
    - claude-opus-4-7
    - claude-opus-4-6
    - claude-sonnet-4-6
    - claude-opus-4-5-20251101
  supportedPlatforms:
    Claude API:
      availability: beta
      note: Only requests that send `billing_policy` need the beta header.
---

<Warning>
  Claude Platform OAuth is a Beta Service: prerelease software provided under your agreement with Anthropic, such as the [Commercial Terms of Service](https://www.anthropic.com/legal/commercial-terms), and the [Service Specific Terms](https://www.anthropic.com/legal/service-specific-terms). Endpoints, parameters, and behavior can change during the beta. It might not be suitable for production use.
</Warning>

Linked billing lets your customers pay for the Claude usage in your product through their own Claude organization. It’s a feature of [Claude Platform OAuth](https://platform.claude.com/docs/en/manage-claude/oauth-apps/overview), so it works through an [OAuth app](https://platform.claude.com/docs/en/manage-claude/oauth-apps/overview#your-oauth-app) that you register for your product. A customer links their organization to your app once. After that, you choose on each Claude API request whether you or the customer pays.

## How it works

Suppose Acme uses your product and already pays Anthropic for its own Claude usage. You create a [user profile](https://platform.claude.com/docs/en/manage-claude/user-profiles) for Acme: a record in your organization that stands for that customer. Someone at Acme clicks the [Link your Claude organization button](https://platform.claude.com/docs/en/manage-claude/oauth-apps/buttons#linked-billing) in your product. On Claude’s approval page, they approve your app. Approving needs the Admin or Billing role in Acme’s Claude organization. They can also set a monthly [spend cap](https://platform.claude.com/docs/en/manage-claude/oauth-apps/linked-billing/what-your-customers-see#spend-caps) for it.

From then on, your back end sends Acme’s Claude API requests as your app’s [operator service account](https://platform.claude.com/docs/en/manage-claude/oauth-apps/linked-billing/set-up-your-app#service-account), a non-human account in your Claude organization. Only that account can bill linked customers. A customer’s own OAuth access token counts as that account, so a request with it can bill that customer and no other. Your back end marks the requests that Acme pays for, and Anthropic bills those to Acme’s organization, not to yours, at Acme’s own rates. The [Linked Billing Beta Terms](https://www.anthropic.com/legal/linked-billing-terms) set out how customers are charged.

### How a connection starts and ends

Linking creates a connection, which ties the customer’s Claude organization to their user profile. The connection belongs to the customer’s organization, not to the person who approved it, so it stays if that person leaves. These are the usual ways a connection ends:

* The customer unlinks your app.
* An Admin of your organization unlinks the customer in the Claude Console.
* Your back end ends the connection through the API.

There are also [less common ways a connection ends](https://platform.claude.com/docs/en/manage-claude/oauth-apps/linked-billing/what-your-customers-see#after-linking). Anthropic doesn’t tell you when a customer unlinks, so [check whether customers are still linked](https://platform.claude.com/docs/en/manage-claude/oauth-apps/linked-billing/manage-customers#check-a-links-status).

### Choose who pays on each request

Each request that your operator service account sends for a linked customer names their user profile in the `anthropic-user-profile-id` header. What’s in the request’s body decides who pays:

* **The customer pays** when the body’s [`billing_policy`](https://platform.claude.com/docs/en/manage-claude/oauth-apps/linked-billing/link-and-bill-a-customer#bill-a-request) field sets `bill_to` to `user_profile`.
* **You pay** when `bill_to` is `self` or when the body has no `billing_policy`.

You can therefore bill some of a customer’s usage to them and pay for the rest yourself. A request sent with the customer’s own access token instead bills only that customer: see [Use a separate credential for each customer](https://platform.claude.com/docs/en/manage-claude/oauth-apps/linked-billing/credential-for-each-customer).

If Anthropic has [limited your organization to billing customers](https://platform.claude.com/docs/en/manage-claude/oauth-apps/linked-billing#limited-to-billing-customers), you can’t pay for requests yourself.

### When a request is refused

If Anthropic can’t bill the customer for a request, the Claude API refuses the request. It never bills you instead. These are the usual causes:

* The customer reached the spend cap that they set for your app, or their organization reached its monthly spend limit.
* No credit on the customer’s account can pay for the request.
* The connection has ended.

You can send a refused request again as one that you pay for. For each refusal and its fix, see [Linked billing errors](https://platform.claude.com/docs/en/manage-claude/oauth-apps/linked-billing/errors).

## When to use it

Linked billing fits a product whose users are mostly Claude Platform customers with their own Claude organization. To offer it, your own organization must pay Anthropic directly, through prepaid credits or invoiced billing.

Some requests can’t be billed to a customer. To serve them, send them as requests that you pay for:

* Requests for a customer whose organization [can’t be billed this way](https://platform.claude.com/docs/en/manage-claude/oauth-apps/linked-billing#eligible-customers)
* Requests to an [endpoint that can’t bill a customer](https://platform.claude.com/docs/en/manage-claude/oauth-apps/linked-billing#which-endpoints-can-bill-a-customer)

### Eligible customers

A customer can be billed this way only if their Claude organization pays Anthropic directly for its API usage, through prepaid credits or invoiced billing. These organizations can’t be billed this way:

* Organizations billed through a cloud marketplace (AWS, Google Cloud, or Azure)
* Organizations that have only a Claude subscription with no Claude API access of their own

An organization that has only a Claude subscription can’t link your app. An organization billed through a cloud marketplace is refused either when it tries to link or on every request that you bill to it. So a completed link doesn’t show that such an organization can be billed.

### Which credits can pay

Not all credit can pay for a request that an app bills to a customer. What can pay depends on the organization that’s billed:

* **When your app bills a customer:** the customer’s organization
* **When another company’s app bills you:** your own organization

Credit bought in the Claude Console for that organization can pay for these requests. If that organization has invoiced billing, it’s invoiced for these requests.

Some promotional credits from Anthropic can’t pay for these requests. These include the monthly API credits that come with Claude Max, Ultra, and Team plans. Credits from Anthropic’s partner, VC, and startup programs aren’t eligible to pay for these requests.

When nothing on that organization’s account can pay for a request, the Claude API can refuse it with a 402. The response doesn’t say whether a lack of credit or a spend limit caused the refusal. See [`linked_organization_spend_limit_reached`](https://platform.claude.com/docs/en/manage-claude/oauth-apps/linked-billing/errors#linked-organization-spend-limit-reached).

### Which endpoints can bill a customer

| Endpoint | Can bill a customer |
| ----- | ----- |
| The Messages API (`/v1/messages`) | Yes, except with [billable code execution](https://platform.claude.com/docs/en/manage-claude/oauth-apps/linked-billing#if-you-use-code-execution) |
| OpenAI SDK compatibility (`/v1/chat/completions`) | Yes |
| [Message Batches](https://platform.claude.com/docs/en/manage-claude/oauth-apps/linked-billing#if-you-use-message-batches) | No |
| Claude Managed Agents | No |

To ask for another endpoint, contact [Anthropic support](https://support.claude.com/en/articles/9015913-how-to-get-support).

## Whose terms and limits apply

<Warning>
  Don’t offer Linked billing to a customer that needs HIPAA, FERPA, or customer-managed encryption key coverage for this usage.
</Warning>

Requests that you bill to a customer still run in your organization:

| Setting | Applies to these requests |
| ----- | ----- |
| Your rate limits, usage tier, model access, and [service tier](https://platform.claude.com/docs/en/api/service-tiers) | Yes |
| Your usage tier’s [monthly spend cap](https://platform.claude.com/docs/en/api/rate-limits#spend-limits) | Yes |
| Your data retention and encryption keys | Yes |
| The customer’s [zero data retention (ZDR)](https://platform.claude.com/docs/en/manage-claude/api-and-data-retention#zero-data-retention-zdr-scope), business associate agreement (BAA), customer-managed encryption keys (CMEK), and IP allowlist | No |
| The customer’s spend cap for your app and their organization’s monthly spend limit | Yes |
| The spend limits you set for your organization and its workspaces | No |

Once your organization reaches your usage tier’s monthly spend cap, the Claude API refuses all its requests, including ones that bill a customer: see [`enforced_spend_limit_reached`](https://platform.claude.com/docs/en/manage-claude/oauth-apps/linked-billing/errors#enforced-spend-limit-reached). Usage that you bill to a customer doesn’t count toward that cap.

## What you may bill

Bill a customer only for the usage that they direct you to make. That’s the Claude usage that the customer and their users cause in your product. Don’t bill them for your own usage, such as testing, evaluations, or work for other customers. The Claude API can’t check this for you, so it’s your responsibility. You accept the [Linked Billing Beta Terms](https://www.anthropic.com/legal/linked-billing-terms) when you create your app.

## Who supports the customer

You support your customers for everything about your app, including the Claude usage that you bill to them. Anthropic gives them only [the approval page and the Linked platforms page](https://platform.claude.com/docs/en/manage-claude/oauth-apps/linked-billing/what-your-customers-see) in their Claude Console. All other questions about your app come to you, so tell your customers how to reach you.

## Rules and special cases

Some features can’t bill a customer, and some treat `billing_policy` in their own way.

### If Anthropic limits your organization to billing customers

An organization that is *limited to billing customers* must bill every model request to a linked user profile. Anthropic sets this limit on some organizations that pass Claude API access on to their customers. The limit has these effects:

* **Model requests that don’t bill a user profile:** The Claude API refuses them with [`linked_billing_required`](https://platform.claude.com/docs/en/manage-claude/oauth-apps/linked-billing/errors#linked-billing-required). Advice to pay for a request yourself doesn’t apply to your organization.
* **Access type:** You can bill only user profiles whose `access_type` is `passthrough`. Requests that bill an `application` profile get `linked_billing_required`.
* **Features that can’t bill a customer:** You can’t use anything that the [endpoint table](https://platform.claude.com/docs/en/manage-claude/oauth-apps/linked-billing#which-endpoints-can-bill-a-customer) lists as unable to bill a customer.
* **Testing:** While your app’s status is **Testing**, you can bill a user profile that is linked to the organization that owns the app. With any other status, those requests get `linked_billing_required`.

To ask about the limit, contact [Anthropic support](https://support.claude.com/en/articles/9015913-how-to-get-support) or your Anthropic account team if you have one.

### If you use Message Batches

Send the requests in a [message batch](https://platform.claude.com/docs/en/build-with-claude/batch-processing) as ones that you pay for: with `bill_to` set to `self` or without `billing_policy`. They’re billed to you as usual. A request in a batch that’s marked for the customer is refused. Its result is `errored` with an `invalid_request_error`, and nobody is billed for it. The batch’s other requests run as usual.

### If you use code execution

A request that bills a customer can’t use [billable code execution features](https://platform.claude.com/docs/en/about-claude/pricing#code-execution-tool): the API refuses it with a 400. Send such requests as ones that you pay for.

### If you count tokens

The token counting endpoint (`/v1/messages/count_tokens`) accepts the `billing_policy` field when the request has the `user-profiles-billing-2026-10-01` beta header, and ignores the field. You don’t need to remove it before you count tokens.

## Availability

Linked billing is in beta on every model.

### API support

#### Claude API

| API | Status | Models |
| ----- | ----- | ----- |
| [Messages API](https://platform.claude.com/docs/en/build-with-claude/working-with-messages) | Beta<sup>1</sup> | [All models](https://platform.claude.com/docs/en/models/overview) |

1. Only requests that send `billing_policy` need the beta header.

### Required beta headers

[Beta headers overview](https://platform.claude.com/docs/en/api/beta-headers)

Beta headers allow you to access experimental features and new model capabilities before they become part of the standard API.

* `user-profiles-billing-2026-10-01`