---
title: Linked billing errors
url: https://platform.claude.com/docs/en/manage-claude/oauth-apps/linked-billing/errors
description: Find what to do about each error that linking or billing a customer can return, with its causes in the order to check them.
featureMetadata:
  status: beta
  betaHeader: user-profiles-billing-2026-10-01
  supportedModels:
    - claude-fable-5-2
    - claude-mythos-5-2
    - claude-fable-5-1
    - claude-mythos-5-1
    - claude-fable-5
    - claude-mythos-5
    - claude-mythos-preview
    - claude-opus-5-6
    - claude-opus-5-5
    - claude-opus-5
    - claude-sonnet-5-6
    - claude-sonnet-5-5
    - claude-sonnet-5
    - claude-haiku-5-5
    - claude-haiku-4-5-20251001
    - claude-opus-4-8
    - claude-opus-4-7
    - claude-opus-4-6
    - claude-sonnet-4-6
    - claude-opus-4-5-20251101
  supportedPlatforms:
    Claude API:
      availability: beta
      note: Only requests that send `billing_policy` need the beta header.
---

<Warning>
  Claude Platform OAuth is a Beta Service: prerelease software provided under your agreement with Anthropic, such as the [Commercial Terms of Service](https://www.anthropic.com/legal/commercial-terms), and the [Service Specific Terms](https://www.anthropic.com/legal/service-specific-terms). Endpoints, parameters, and behavior can change during the beta. It might not be suitable for production use.
</Warning>

These are the errors that `auth.claude.com` returns while linking and the Claude API returns while billing, apart from a [failed refresh](https://platform.claude.com/docs/en/manage-claude/oauth-apps/linked-billing/credential-for-each-customer#if-a-refresh-fails).

## While linking

These errors arrive on your redirect URI or from the code exchange. A connection is the record that ties a customer’s Claude organization to one of your [user profiles](https://platform.claude.com/docs/en/manage-claude/user-profiles). In each case, no connection is made. For the standard OAuth errors, see [OAuth endpoints and parameters](https://platform.claude.com/docs/en/manage-claude/oauth-apps/endpoints-and-parameters#errors).

### `access_denied`

First, check your app: causes 3 and 4 are yours to fix.

Otherwise, tell the person that linking didn’t complete, and don’t assume that they declined. Ask them to check which Claude account they signed in with and their role in the organization they want to link. To let them try again, [send them to approve](https://platform.claude.com/docs/en/manage-claude/oauth-apps/linked-billing/link-and-bill-a-customer#send-them-to-approve) with a new pushed authorization request.

For these causes, your redirect URI receives `error=access_denied` with your `state` value:

1. The person clicked **Cancel** on an approval screen.

2. The approval page had no organization to offer, and the person clicked the button that returns to your app. That happens when:

   * the person doesn’t have the Admin or Billing role in any Claude organization
   * your app is live, and the person’s only organization is the one that owns it
   * the user profile that you sent is linked to an organization that the person can’t approve for, though you might get [`user_profile_already_linked`](https://platform.claude.com/docs/en/manage-claude/oauth-apps/linked-billing/errors#user-profile-already-linked) instead
   * the person’s only organizations are of a kind that can’t link: see [eligible customers](https://platform.claude.com/docs/en/manage-claude/oauth-apps/linked-billing#eligible-customers)

3. Your app’s **Who can link** setting reads “only” after your organization’s name. Nobody can link such an app. On its **Settings** tab, select **Any Claude user** and click **Save changes**.

4. Your app isn’t live, the person isn’t on its **Test users** list, and they clicked the button that returns to your app. [Add them as a test user](https://platform.claude.com/docs/en/manage-claude/oauth-apps/linked-billing/test-and-publish#add-test-users), or [publish the app](https://platform.claude.com/docs/en/manage-claude/oauth-apps/linked-billing/test-and-publish#publish-the-app).

For these causes, `error_description` reads `the user declined the request`, so it can’t tell you which one happened. If it reads `the request cannot be approved for this organization` instead, the organization that the person selected can’t approve your app. Ask them to select another.

### `user_profile_already_linked`

Each customer’s organization can have only one connection to your app at a time, and so can each of your profiles. `error_description` says which of these two causes applies:

1. **The organization already has a connection** through another of your profiles. In this case, `error_description` starts `This organization already has an active connection`. On your [User profiles page](https://platform.claude.com/customers/user-profiles), look for another profile of this customer that shows as **Linked**. Anthropic doesn’t show which organization a profile is linked to, so confirm with the customer that the linked organization is theirs.

   * **You find it:** Bill the customer through that profile, or [unlink that profile](https://platform.claude.com/docs/en/manage-claude/oauth-apps/linked-billing/manage-customers#unlink-a-customer) and send the customer to approve again with the profile that was refused.
   * **None of this customer’s profiles is linked:** The person might have selected an organization that belongs to another of your customers. Send them to approve again, and ask them to check which organization they select.

2. **The profile you sent already has a connection** to another organization. In this case, `error_description` starts `This user profile already has an active connection`. The person might be signed in to an account that can’t approve for the linked organization. Unlinking stops billing this profile’s customer, so first ask them whether they want to move to another organization.

   * **They want to stay:** Keep the connection. If you still need an approval, have a person with the Admin or Billing role in the linked organization approve with the same profile: see [If a customer approves again](https://platform.claude.com/docs/en/manage-claude/oauth-apps/linked-billing/link-and-bill-a-customer#if-a-customer-approves-again).
   * **They want to move:** Follow [Move a customer to another organization](https://platform.claude.com/docs/en/manage-claude/oauth-apps/linked-billing/manage-customers#move-a-customer-to-another-organization).

You can’t catch this error early: the pushed authorization request succeeds.

The error arrives in one of two places:

* **On your redirect URI:** If the person returns to your app, the redirect carries `error=user_profile_already_linked` with your `state` value. For cause 1, `auth.claude.com` has already asked them to contact you with this error code.
* **From the token endpoint:** The code exchange returns it if the connection was made after the approval.

The error doesn’t name the profile that holds the connection.

### No redirect

If the person comes back to your product without a callback, send them to approve again with a new pushed authorization request. You get no callback and can’t tell these cases apart:

* The person closed the approval page.
* The `request_uri` had expired. It expires 10 minutes after you create it.
* The `request_uri` was already used. Each one works once.

In the last two cases, the approval page displays an error and doesn’t send the browser back to your app.

### `unauthorized_client` from the code exchange

Check your app’s setup in the Claude Console, fix what’s missing, and exchange the same code again. This refusal doesn’t use up the code, which lasts 5 minutes.

| Check | `error_description` | Fix |
| ----- | ----- | ----- |
| The app has an operator service account | `the client is not registered for this grant` | [Choose an operator service account](https://platform.claude.com/docs/en/manage-claude/oauth-apps/linked-billing/set-up-your-app#service-account) |
| The app has a default workspace that isn’t archived | Names the workspace problem | [Choose a default workspace](https://platform.claude.com/docs/en/manage-claude/oauth-apps/linked-billing/set-up-your-app#default-workspace) |
| The operator service account is a member of that workspace | Names the workspace problem | [Choose a workspace](https://platform.claude.com/docs/en/manage-claude/oauth-apps/linked-billing/set-up-your-app#default-workspace) that the account is a member of, such as the built-in workspace named **Default** |

A saved change can take a few minutes to reach `auth.claude.com`, so if the exchange is refused again, wait and retry. If the code expires first, send the customer to approve again.

If the Console says that the service account no longer exists, see [If you change the service account](https://platform.claude.com/docs/en/manage-claude/oauth-apps/linked-billing/set-up-your-app#if-you-change-the-service-account). For any other cause, contact [Anthropic support](https://support.claude.com/en/articles/9015913-how-to-get-support) or your Anthropic account team if you have one.

## While billing

A request that the Claude API refuses before Claude starts a reply bills no one. Where the error’s details are depends on the endpoint:

| Endpoint | Where the error code is | Request ID header |
| ----- | ----- | ----- |
| `/v1/messages` | `error.details.error_code` | `request-id` |
| `/v1/chat/completions` | Not sent | `x-request-id` |

On `/v1/chat/completions`, the error takes another form:

* `error.type` is `invalid_request_error`.
* `error.code` holds the error type, such as `billing_error`, not one of the error codes in this page’s headings.

Match on the HTTP status and `error.code`. The two `402` errors look alike there, and so do the `403` errors, so follow every entry that fits. A `401` for an access token has the `/v1/messages` form and the `request-id` header on both endpoints.

A refusal on `/v1/messages` has this form:

```json
{
  "type": "error",
  "error": {
    "type": "billing_error",
    "message": "...",
    "details": {
      "error_code": "linked_organization_spend_limit_reached"
    }
  }
}
```

The `401` and `503` errors later on this page have no error code. On `/v1/messages`, match them on the status and `error.type`.

In the Anthropic SDK, catch the error class for the HTTP status, then read the error code from its `error_code` (typescript: `errorCode`; csharp: `ErrorCode`; go: `ErrorCode()`; java: `errorCode()`; php: `getErrorCode()`). The class for a `402` is `PaymentRequiredError` (ruby: `Anthropic::Errors::PaymentRequiredError`; java, php: `PaymentRequiredException`; csharp: `AnthropicPaymentRequiredException`; go: `*anthropic.Error`), and the class for a `403` is `PermissionDeniedError` (ruby: `Anthropic::Errors::PermissionDeniedError`; java, php: `PermissionDeniedException`; csharp: `AnthropicForbiddenException`; go: `*anthropic.Error`).

Outside Go, each class covers every error with its status. Go has one type, `*anthropic.Error`, for every status: check its `StatusCode`. One code can also arrive inside a streamed reply: see [`linked_organization_billing_unavailable`](https://platform.claude.com/docs/en/manage-claude/oauth-apps/linked-billing/errors#linked-organization-billing-unavailable).

Log the whole `error.message` and the request ID of each refused request.

To serve a refused customer at your own cost, send the request again [as one that you pay for](https://platform.claude.com/docs/en/manage-claude/oauth-apps/linked-billing/link-and-bill-a-customer#you-pay), with `bill_to: "self"` in `billing_policy`. Send it as your [operator service account](https://platform.claude.com/docs/en/manage-claude/oauth-apps/linked-billing/set-up-your-app#service-account), not with a customer’s access token. An organization that Anthropic has [limited to billing customers](https://platform.claude.com/docs/en/manage-claude/oauth-apps/linked-billing#limited-to-billing-customers) can’t pay for requests itself.

For a `402` or `403`, sending the same request again doesn’t help while the cause lasts. A new connection’s first seconds are an exception: see [`user_profile_billing_not_authorized`](https://platform.claude.com/docs/en/manage-claude/oauth-apps/linked-billing/errors#user-profile-billing-not-authorized).

A request that fits causes of both `user_profile_billing_not_authorized` and `user_profile_not_billable` can get either code. One example is a request with the wrong credential for a customer who also isn’t linked. Handle the two codes together, and if one entry’s causes don’t explain a refusal, check the other’s.

### 403 `user_profile_billing_not_authorized`

No connection lets your request bill the user profile it names. The response doesn’t say why. To tell causes 2 to 4 apart, [check whether the customer is linked](https://platform.claude.com/docs/en/manage-claude/oauth-apps/linked-billing/manage-customers#check-a-links-status) through the app you expect.

Check these causes in order:

1. **Your request.** The request must name the user profile that this customer linked. It must also authenticate as the operator service account of the app that they linked through, or with that connection’s access token. The service account of another of your apps gets this error if the customer hasn’t linked through that app. Correct the request: a new connection doesn’t help.

2. **The customer hasn’t linked through this app.** The [connection status](https://platform.claude.com/docs/en/manage-claude/oauth-apps/linked-billing/manage-customers#check-a-links-status) reads `not_connected`. A profile linked only through another of your apps, such as a [separate test app](https://platform.claude.com/docs/en/manage-claude/oauth-apps/linked-billing/set-up-your-app#if-you-run-several-apps), isn’t linked to this one. Until the customer [links through this app](https://platform.claude.com/docs/en/manage-claude/oauth-apps/linked-billing/link-and-bill-a-customer#send-them-to-approve), a request can bill only you, with `bill_to: "self"`.

3. **The connection has ended.** The connection status reads `disconnected`, and the profile shows as **Unlinked** on your [User profiles page](https://platform.claude.com/customers/user-profiles). The status’s `last_revoked_reason.type` says why. Until the customer [links again](https://platform.claude.com/docs/en/manage-claude/oauth-apps/linked-billing/manage-customers#link-a-customer-again), a request can bill only you, with `bill_to: "self"`.

4. **The connection status reads `connected`, and the request is still refused.**

   * **A new connection:** A new connection usually works at once, but it can take about 10 seconds after the code exchange. If the connection is that new, wait until about 10 seconds have passed since the exchange and then send the request once more.
   * **An earlier connection’s access token:** A customer’s access token works only for the connection that issued it. After that connection ends, a request with its token can get this error or a [`401 authentication_error`](https://platform.claude.com/docs/en/manage-claude/oauth-apps/linked-billing/errors#authentication-error), even if the customer has linked again. Use the new connection’s access token.
   * **Neither:** Send a refused request’s ID to [Anthropic support](https://support.claude.com/en/articles/9015913-how-to-get-support) or to your Anthropic account team if you have one.

### 403 `user_profile_not_billable`

Find the cause before you ask the customer to link again, because linking the same organization again can fix only cause 2.

Check these causes in order:

1. **Your request’s credential.** The request must authenticate as your app’s [operator service account](https://platform.claude.com/docs/en/manage-claude/oauth-apps/linked-billing/set-up-your-app#service-account) or with a customer’s access token. Any other credential is refused, such as an API key that isn’t bound to a service account. So is a service account that operates no OAuth app, such as an [operator that you replaced](https://platform.claude.com/docs/en/manage-claude/oauth-apps/linked-billing/set-up-your-app#if-you-change-the-service-account). Correct the request.

2. **Operator-only authentication.** If you [turned off operator-only authentication](https://platform.claude.com/docs/en/manage-claude/oauth-apps/linked-billing/credential-for-each-customer#turn-off-operator-only-authentication), only a customer’s own access token can bill them. A request from your service account alone is refused, even though the customer shows as **Linked**.

   * **You hold the customer’s access token:** Send the request with it. If it has expired, [refresh the OAuth tokens](https://platform.claude.com/docs/en/manage-claude/oauth-apps/linked-billing/credential-for-each-customer#refresh-the-tokens) first.
   * **You hold no refresh token, or the refresh returns `invalid_grant`:** [Link the customer again](https://platform.claude.com/docs/en/manage-claude/oauth-apps/linked-billing/manage-customers#link-a-customer-again).

3. **The customer’s organization.** You can’t see its status from your side, so ask the customer how their organization pays for its Claude API usage.

   * **It isn’t eligible:** It must [pay Anthropic directly](https://platform.claude.com/docs/en/manage-claude/oauth-apps/linked-billing#eligible-customers). Some organizations billed through a cloud marketplace can link, and then every request that you bill to them gets this error.
   * **It has no billing set up:** A new organization can link before it has billing set up. Until then, it gets this error, not the out-of-credit `402`. Ask the customer to buy credits on their [Billing page](https://platform.claude.com/spending/billing) and then send the request again. A purchase can take some time to apply, so if you still get this error or [`linked_organization_spend_limit_reached`](https://platform.claude.com/docs/en/manage-claude/oauth-apps/linked-billing/errors#linked-organization-spend-limit-reached), try again later.

4. **Something only Anthropic can see.** The customer shows as **Linked**, and your request is correct. Send a refused request’s ID to [Anthropic support](https://support.claude.com/en/articles/9015913-how-to-get-support) or to your Anthropic account team if you have one.

### 403 `linked_billing_required`

Send the request [as one that your customer pays for](https://platform.claude.com/docs/en/manage-claude/oauth-apps/linked-billing/link-and-bill-a-customer#your-customer-pays).

Anthropic has [limited your organization to billing customers](https://platform.claude.com/docs/en/manage-claude/oauth-apps/linked-billing#limited-to-billing-customers), so you can’t pay for requests yourself.

Check these causes in order:

1. **The request doesn’t bill a customer.** It neither sets `bill_to: "user_profile"` in `billing_policy` nor uses a [customer’s access token](https://platform.claude.com/docs/en/manage-claude/oauth-apps/linked-billing/credential-for-each-customer#call-claude-with-a-token).
2. **The user profile is linked to the organization that owns your app.** That link works only while the app’s status is **Testing**. Bill a customer’s profile instead.
3. **The user profile’s `access_type` isn’t `passthrough`.** Update the profile with `"access_type": "passthrough"`. The change can take about 10 minutes to take effect.

Where this page says to send a request billed to you, that fix doesn’t work for your organization.

### 402 `linked_organization_spend_limit_reached`

Ask a person with the Admin or Billing role at the customer to check these in the Claude Console. The response doesn’t say which one applies:

* **Their spend cap for your app:** On the page for your app under [Linked platforms](https://platform.claude.com/keys/linked-platforms), they can set or raise it. A cap set there replaces the default cap that they set for all linked platforms.
* **Their organization’s monthly spend limit:** Under [Spend limits](https://platform.claude.com/spending/spend-limits), they can raise it.
* **Their credit balance:** On their [Billing page](https://platform.claude.com/spending/billing), they can buy credits. A purchase can take some time to apply, so a request soon after it can still get this error. If so, try again later. Some credits can’t pay for these requests: see [Which credits can pay](https://platform.claude.com/docs/en/manage-claude/oauth-apps/linked-billing#which-credits-can-pay). A balance above $0 USD can therefore still get this error.

While your app isn’t live, a cap can’t go above $50 USD. A refusal at $50 USD then lasts until the next month begins (UTC): see [Caps while testing](https://platform.claude.com/docs/en/manage-claude/oauth-apps/linked-billing/test-and-publish#caps-while-testing).

An organization that has billing set up but no credit gets this code. One whose billing isn’t set up yet gets [`user_profile_not_billable`](https://platform.claude.com/docs/en/manage-claude/oauth-apps/linked-billing/errors#user-profile-not-billable).

### 402 `linked_organization_billing_unavailable`

What to do depends on when the error arrives:

* **Before a reply starts:** Anthropic can’t bill the customer’s organization, for example because it’s suspended. The response doesn’t say why. Ask the customer to check their Claude account and their billing status with Anthropic.
* **After Claude has started a reply:** Usually, the organization’s credit ran out, though a suspension can also cut a reply. Ask the customer to buy credits on their [Billing page](https://platform.claude.com/spending/billing) or to check their account.

A request that isn’t streamed gets an HTTP `402` in both cases, so follow both. A customer who has no credit when the request arrives gets [`linked_organization_spend_limit_reached`](https://platform.claude.com/docs/en/manage-claude/oauth-apps/linked-billing/errors#linked-organization-spend-limit-reached) instead.

On a streamed reply, the HTTP status is already `200` when the reply is cut, and the error arrives in the stream:

* **On `/v1/messages`:** As an `error` event whose `error.type` is `billing_error` and whose `error.details.error_code` is this code. The SDK’s class for a `402` doesn’t catch it.
* **On `/v1/chat/completions`:** As a last `data:` line that holds an OpenAI error object, with `billing_error` in `error.code` and no `[DONE]` after it.

No one pays for the reply that was cut. If the request had already finished a step, such as Claude’s turn before a web search, the customer pays for that step.

### 400 `user_profile_required`

Send the customer’s user profile ID in the `anthropic-user-profile-id` header. The request set `bill_to: "user_profile"` without it. A request with a [customer’s access token](https://platform.claude.com/docs/en/manage-claude/oauth-apps/linked-billing/credential-for-each-customer#call-claude-with-a-token) doesn’t need the header.

### 401 `authentication_error`

Send the request again with the customer’s newest access token, or [refresh the OAuth tokens](https://platform.claude.com/docs/en/manage-claude/oauth-apps/linked-billing/credential-for-each-customer#refresh-the-tokens). [Link the customer again](https://platform.claude.com/docs/en/manage-claude/oauth-apps/linked-billing/manage-customers#link-a-customer-again) only if their profile shows as **Unlinked**, you hold no refresh token for them, or the refresh returns `invalid_grant`.

This entry covers requests with a customer’s access token, which no longer works: it expired, a refresh replaced it, or it was revoked. A refresh revokes the earlier token too, so “revoked” in `error.message` doesn’t alone mean that the connection ended. After a connection ends, each request with its token can get this error or a [`403 user_profile_billing_not_authorized`](https://platform.claude.com/docs/en/manage-claude/oauth-apps/linked-billing/errors#user-profile-billing-not-authorized), in no fixed order.

### 429 `enforced_spend_limit_reached`

[Request a higher monthly spend cap](https://platform.claude.com/docs/en/api/rate-limits#requesting-higher-limits) for your organization, or wait until the next month begins (UTC). Sending the request again doesn’t help, even as one that you pay for.

Your organization reached your usage tier’s monthly spend cap. The customer’s spend cap for your app isn’t the cause, so the customer can’t fix it. See [Reaching your spend cap](https://platform.claude.com/docs/en/api/rate-limits#reaching-your-spend-cap).

### 503 `overloaded_error`

Retry with backoff. If the response has a `retry-after` header, wait at least that long. The Claude API couldn’t confirm whether it can bill the customer, so it didn’t serve or bill the request. A request that doesn’t bill a customer gets this error if the Claude API can’t read your organization’s billing settings.

### Other errors with no code

| Status and type | Cause | Fix |
| ----- | ----- | ----- |
| `400 invalid_request_error` | The `anthropic-user-profile-id` header holds an ID that is malformed or isn’t one of your organization’s user profiles | Send the customer’s user profile ID |
| `400 invalid_request_error` | The request sends `billing_policy` without the `user-profiles-billing-2026-10-01` beta header | Add the beta header |
| `400 invalid_request_error` | `billing_policy` has a missing or invalid field | Correct `billing_policy` |
| `400 invalid_request_error` | The request bills a customer and uses [billable code execution features](https://platform.claude.com/docs/en/about-claude/pricing#code-execution-tool) | Send it as your operator service account, billed to you |
| `invalid_request_error` in an `errored` batch result | A request in a batch bills a customer: see [If you use Message Batches](https://platform.claude.com/docs/en/manage-claude/oauth-apps/linked-billing#if-you-use-message-batches) | Send it billed to you |
| `400 invalid_request_error` | The request uses a customer’s access token and sets `bill_to: "self"` | Send requests that you pay for as your operator service account |
| `400 invalid_request_error` | The request uses a customer’s access token and names another user profile | Name only that customer’s profile |
| `403 permission_error` | The request uses a customer’s access token on an endpoint that doesn’t take it, such as [Message Batches](https://platform.claude.com/docs/en/build-with-claude/batch-processing) | Send it as your operator service account |
| `403 permission_error` | Anthropic doesn’t bill your organization directly, so it can’t bill customers on your behalf | Bill customers from an organization that pays Anthropic directly |

An organization that Anthropic has [limited to billing customers](https://platform.claude.com/docs/en/manage-claude/oauth-apps/linked-billing#limited-to-billing-customers) can’t use Message Batches. Creating a batch returns a `403 permission_error` with no error code.