---
title: Manage linked customers
url: https://platform.claude.com/docs/en/manage-claude/oauth-apps/linked-billing/manage-customers
description: "Check and manage linked customers: see their usage, unlink them or link them again, and move them to another organization or off their API key."
---

<Warning>
  Claude Platform OAuth is a Beta Service: prerelease software provided under your agreement with Anthropic, such as the [Commercial Terms of Service](https://www.anthropic.com/legal/commercial-terms), and the [Service Specific Terms](https://www.anthropic.com/legal/service-specific-terms). Endpoints, parameters, and behavior can change during the beta. It might not be suitable for production use.
</Warning>

After customers link, you manage them from the Claude Console and from your back end. Each customer has a [user profile](https://platform.claude.com/docs/en/manage-claude/user-profiles) in your organization, which you created to link them. Linking creates a connection, the record that ties the customer’s Claude organization to that profile.

## Before you begin

* **The customer’s IDs:** the user profile ID (`uprof_…`) and the `connection_id` (`ocon_…`) that you stored when you [linked the customer](https://platform.claude.com/docs/en/manage-claude/oauth-apps/linked-billing/link-and-bill-a-customer#save-the-connection-and-its-tokens).
* **To check a customer’s status or use the unlink endpoint:** your app’s [operator service account](https://platform.claude.com/docs/en/manage-claude/oauth-apps/linked-billing/set-up-your-app#service-account) with an access token from [Workload Identity Federation](https://platform.claude.com/docs/en/manage-claude/workload-identity-federation). The token must come from a federation rule with the `workspace:developer` scope, which is the default.
* **To unlink through `auth.claude.com`:** your app’s [client authentication](https://platform.claude.com/docs/en/manage-claude/oauth-apps/linked-billing/set-up-your-app#set-up-client-authentication). The samples read a client assertion from the file that the `CLIENT_ASSERTION_FILE` environment variable names, or you paste one in place of `YOUR_CLIENT_ASSERTION_JWT`. It’s a JWT for your app’s **Expected audience**.
* **To read usage from your back end:** an [Admin API credential](https://platform.claude.com/docs/en/manage-claude/oauth-apps/linked-billing/manage-customers#if-you-read-usage-from-your-back-end).

## View customers and usage

Open the [User profiles](https://platform.claude.com/customers/user-profiles) page in the Console. Your app’s **Overview** tab also lists its linked customers. For each user profile, the User profiles page lists **Requests**, **Tokens**, and **Your spend** over the last 28 days. Click a profile to see its usage over the last 7, 28, or 90 days.

* A profile with an active connection reads **Linked**, one whose connection has ended reads **Unlinked**, and one never linked reads **Not linked**. Only members with the Admin role see these statuses and **Unlink**.
* **Your spend** is your own cost for the profile’s requests, before Anthropic applies any credits.
* A request that the customer pays for adds to **Requests** and **Tokens** and adds nothing to **Your spend**.
* The page doesn’t display what the customer paid or the customer’s rates.

The figures refresh about once an hour, and a request can take a few hours to appear.

Don’t use these figures to stop a customer’s usage at an amount that you choose. The customer’s own [spend caps](https://platform.claude.com/docs/en/manage-claude/oauth-apps/linked-billing/what-your-customers-see#spend-caps) do that.

## Check whether a customer is linked

From your back end, call `GET /v1/user_profiles/{id}` with the customer’s user profile ID. Send your app’s client ID in `oauth_app_id`, and send the `user-profiles-search-2026-08-30` beta header. Authenticate as your operator service account. The SDK doesn’t send `oauth_app_id`, so the sample calls the endpoint over HTTP.

In this sample, `ANTHROPIC_AUTH_TOKEN` holds the service account’s access token, which you [get from your workload](https://platform.claude.com/docs/en/manage-claude/workload-identity-federation#authenticate-from-your-workload). Set the variable only where you run cURL: the SDK and CLI would use it in place of federation.

<CodeGroup exclude="shell:CLI, python, typescript, csharp, go, java, php, ruby">
  ```bash cURL
  curl "https://api.anthropic.com/v1/user_profiles/uprof_01HV9Z?oauth_app_id=clid_01ABcDeFgHiJkLmNoPqRsTuV" \
    -H "authorization: Bearer $ANTHROPIC_AUTH_TOKEN" \
    -H "anthropic-version: 2026-10-21" \
    -H "anthropic-beta: user-profiles-search-2026-08-30"
  ```
</CodeGroup>

In the response, `connection_status.type` describes the profile’s connection to your app:

| `connection_status.type` | In the Console | Meaning |
| ----- | ----- | ----- |
| `connected` | **Linked** | A connection to your app is active |
| `disconnected` | **Unlinked** | The profile was linked, and its connections have ended |
| `not_connected` | **Not linked** | The profile has never been linked to your app |

A `connected` status doesn’t promise that a request bills the customer. On every request that bills a customer, handle the `403` codes and the two `402` [billing errors](https://platform.claude.com/docs/en/manage-claude/oauth-apps/linked-billing/errors#while-billing).

For a `disconnected` profile, these fields say more. The reasons listed are examples:

| Field | What it says |
| ----- | ----- |
| `last_revoked_at` | When the last connection ended |
| `last_revoked_reason.type` | Why. `revoked_by_admin`: a member of the customer’s organization with the Admin or Billing role unlinked your app. `revoked_by_app_owner`: your organization or your back end unlinked the customer. |

For any status, `oauth_connections.data` lists the profile’s connections to your app, up to 100, with `truncated` set when the list might be incomplete.

## Unlink a customer

<Warning>
  Unlinking stops new requests that bill the customer until you exchange the code of a new approval.
</Warning>

In the Console, you can unlink a customer in two places:

* **Your app’s Overview tab:** Under **Linked customers**, **Unlink** in the customer’s row menu ends their connection to that app only.
* **The User profiles page:** **Unlink** is in a profile’s row menu and at the top right of its page. It ends the profile’s connections to all of your apps, test apps included.

From your back end, send a revocation request to `auth.claude.com` with your app’s client authentication and one of these:

* **`connection_id`:** Ends that one connection. Use it when you have it.
* **`user_profile_id`:** Sent in place of `connection_id`, it ends every connection of your app on that profile. That includes one the customer made after you stored your IDs.

<CodeGroup exclude="shell:CLI">
  ```bash cURL
  curl https://auth.claude.com/v1/oauth/revoke \
    -H "content-type: application/json" \
    -d @- <<'JSON'
  {
    "connection_id": "ocon_01HV9Z",
    "client_id": "clid_01ABcDeFgHiJkLmNoPqRsTuV",
    "client_assertion_type": "urn:ietf:params:oauth:client-assertion-type:jwt-bearer",
    "client_assertion": "YOUR_CLIENT_ASSERTION_JWT"
  }
  JSON
  ```

  <CodeGroupItem language="CLI">
    The `ant` CLI has no command for `auth.claude.com`. Send the request with cURL or in your application’s language.
  </CodeGroupItem>

  ```python Python
  import os
  from pathlib import Path

  import httpx2  # comes with the Anthropic SDK

  # The connection ID that you stored when you linked the customer
  connection_id = "ocon_01HV9Z"

  assertion_file = Path(os.environ["CLIENT_ASSERTION_FILE"])

  response = httpx2.post(
      "https://auth.claude.com/v1/oauth/revoke",
      json={
          "connection_id": connection_id,
          "client_id": "clid_01ABcDeFgHiJkLmNoPqRsTuV",
          "client_assertion_type": "urn:ietf:params:oauth:client-assertion-type:jwt-bearer",
          "client_assertion": assertion_file.read_text().strip(),
      },
      timeout=10,
  )
  if not response.is_success:
      raise RuntimeError(f"Revoke failed: {response.status_code} {response.text}")

  print(response.json()["revoked_connection_ids"])
  ```

  ```typescript TypeScript
  import { readFile } from "node:fs/promises";

  // The connection ID that you stored when you linked the customer
  const connectionId = "ocon_01HV9Z";

  const jwt = await readFile(process.env.CLIENT_ASSERTION_FILE!, "utf8");

  const response = await fetch("https://auth.claude.com/v1/oauth/revoke", {
    method: "POST",
    redirect: "error",
    signal: AbortSignal.timeout(10_000),
    headers: { "content-type": "application/json" },
    body: JSON.stringify({
      connection_id: connectionId,
      client_id: "clid_01ABcDeFgHiJkLmNoPqRsTuV",
      client_assertion_type: "urn:ietf:params:oauth:client-assertion-type:jwt-bearer",
      client_assertion: jwt.trim()
    })
  });
  if (!response.ok) {
    throw new Error(`Revoke failed: ${response.status} ${await response.text()}`);
  }

  const result = (await response.json()) as { revoked_connection_ids: string[] };
  console.log(result.revoked_connection_ids);
  ```

  ```csharp C#
  using System.Net.Http.Json;
  using System.Text.Json;

  // The connection ID that you stored when you linked the customer
  var connectionId = "ocon_01HV9Z";

  var assertionFile = Environment.GetEnvironmentVariable("CLIENT_ASSERTION_FILE")!;
  var jwt = await File.ReadAllTextAsync(assertionFile);

  using var http = new HttpClient { Timeout = TimeSpan.FromSeconds(10) };
  using var response = await http.PostAsJsonAsync(
      "https://auth.claude.com/v1/oauth/revoke",
      new Dictionary<string, string>
      {
          ["connection_id"] = connectionId,
          ["client_id"] = "clid_01ABcDeFgHiJkLmNoPqRsTuV",
          ["client_assertion_type"] = "urn:ietf:params:oauth:client-assertion-type:jwt-bearer",
          ["client_assertion"] = jwt.Trim(),
      }
  );
  if (!response.IsSuccessStatusCode)
  {
      var details = await response.Content.ReadAsStringAsync();
      throw new HttpRequestException($"Revoke failed: {(int)response.StatusCode} {details}");
  }

  var result = await response.Content.ReadFromJsonAsync<JsonElement>();
  Console.WriteLine(result.GetProperty("revoked_connection_ids"));
  ```

  ```go Go
  import (
  	"bytes"
  	"encoding/json"
  	"fmt"
  	"io"
  	"log"
  	"net/http"
  	"os"
  	"strings"
  	"time"
  )

  func main() {
  	// The connection ID that you stored when you linked the customer
  	connectionID := "ocon_01HV9Z"

  	jwt, err := os.ReadFile(os.Getenv("CLIENT_ASSERTION_FILE"))
  	if err != nil {
  		log.Fatal(err)
  	}

  	body, err := json.Marshal(map[string]string{
  		"connection_id":         connectionID,
  		"client_id":             "clid_01ABcDeFgHiJkLmNoPqRsTuV",
  		"client_assertion_type": "urn:ietf:params:oauth:client-assertion-type:jwt-bearer",
  		"client_assertion":      strings.TrimSpace(string(jwt)),
  	})
  	if err != nil {
  		log.Fatal(err)
  	}

  	httpClient := &http.Client{Timeout: 10 * time.Second}
  	endpoint := "https://auth.claude.com/v1/oauth/revoke"
  	response, err := httpClient.Post(endpoint, "application/json", bytes.NewReader(body))
  	if err != nil {
  		log.Fatal(err)
  	}
  	defer response.Body.Close()
  	if response.StatusCode/100 != 2 {
  		details, _ := io.ReadAll(response.Body)
  		log.Fatalf("revoke failed: %d %s", response.StatusCode, details)
  	}

  	var result struct {
  		RevokedConnectionIDs []string `json:"revoked_connection_ids"`
  	}
  	if err := json.NewDecoder(response.Body).Decode(&result); err != nil {
  		log.Fatal(err)
  	}
  	fmt.Println(result.RevokedConnectionIDs)
  }
  ```

  ```java Java
  import module java.base;
  import module java.net.http;
  import com.fasterxml.jackson.databind.ObjectMapper; // Jackson comes with the Anthropic SDK

  void main() throws Exception {
      // The connection ID that you stored when you linked the customer
      var connectionId = "ocon_01HV9Z";

      var jwt = Files.readString(Path.of(System.getenv("CLIENT_ASSERTION_FILE")));

      var mapper = new ObjectMapper();
      var body = mapper.createObjectNode()
          .put("connection_id", connectionId)
          .put("client_id", "clid_01ABcDeFgHiJkLmNoPqRsTuV")
          .put("client_assertion_type", "urn:ietf:params:oauth:client-assertion-type:jwt-bearer")
          .put("client_assertion", jwt.strip());

      var request = HttpRequest.newBuilder(URI.create("https://auth.claude.com/v1/oauth/revoke"))
          .header("content-type", "application/json")
          .timeout(Duration.ofSeconds(10))
          .POST(HttpRequest.BodyPublishers.ofString(body.toString()))
          .build();
      var response = HttpClient.newHttpClient().send(request, HttpResponse.BodyHandlers.ofString());
      if (response.statusCode() / 100 != 2) {
          throw new IOException("Revoke failed: " + response.statusCode() + " " + response.body());
      }

      IO.println(mapper.readTree(response.body()).get("revoked_connection_ids"));
  }
  ```

  ```php PHP
  // The connection ID that you stored when you linked the customer
  $connectionId = 'ocon_01HV9Z';

  $jwt = file_get_contents((string) getenv('CLIENT_ASSERTION_FILE'))
      ?: throw new \RuntimeException('Cannot read the client assertion file');

  $body = json_encode([
      'connection_id' => $connectionId,
      'client_id' => 'clid_01ABcDeFgHiJkLmNoPqRsTuV',
      'client_assertion_type' => 'urn:ietf:params:oauth:client-assertion-type:jwt-bearer',
      'client_assertion' => trim($jwt),
  ], JSON_THROW_ON_ERROR);

  $context = stream_context_create(['http' => [
      'method' => 'POST',
      'header' => 'content-type: application/json',
      'content' => $body,
      'timeout' => 10,
      'ignore_errors' => true, // keep the body of an error response
  ]]);
  $response = file_get_contents('https://auth.claude.com/v1/oauth/revoke', context: $context);
  $status = http_get_last_response_headers()[0] ?? '';
  if ($response === false || !preg_match('{^HTTP/\S+ 2}', $status)) {
      throw new \RuntimeException("Revoke failed: {$status} {$response}");
  }

  /** @var array{revoked_connection_ids: list<string>} $result */
  $result = json_decode($response, associative: true, flags: JSON_THROW_ON_ERROR);
  echo implode(', ', $result['revoked_connection_ids']), PHP_EOL;
  ```

  ```ruby Ruby
  require "json"
  require "net/http"

  # The connection ID that you stored when you linked the customer
  connection_id = "ocon_01HV9Z"

  jwt = File.read(ENV.fetch("CLIENT_ASSERTION_FILE"))

  body = {
    connection_id:,
    client_id: "clid_01ABcDeFgHiJkLmNoPqRsTuV",
    client_assertion_type: "urn:ietf:params:oauth:client-assertion-type:jwt-bearer",
    client_assertion: jwt.strip
  }
  response = Net::HTTP.start("auth.claude.com", 443, use_ssl: true, read_timeout: 10) do |http|
    http.post("/v1/oauth/revoke", body.to_json, "content-type" => "application/json")
  end
  raise "Revoke failed: #{response.code} #{response.body}" unless response.is_a?(Net::HTTPSuccess)

  puts(JSON.parse(response.body).fetch("revoked_connection_ids"))
  ```

  ```rust Rust
  // cargo add reqwest --features json
  use std::{env, time::Duration};

  use anyhow::ensure;
  use serde_json::{Value, json};
  use tokio::fs;

  #[tokio::main]
  async fn main() -> anyhow::Result<()> {
      // The connection ID that you stored when you linked the customer
      let connection_id = "ocon_01HV9Z";

      let assertion = fs::read_to_string(env::var("CLIENT_ASSERTION_FILE")?).await?;

      let request = json!({
          "connection_id": connection_id,
          "client_id": "clid_01ABcDeFgHiJkLmNoPqRsTuV",
          "client_assertion_type": "urn:ietf:params:oauth:client-assertion-type:jwt-bearer",
          "client_assertion": assertion.trim(),
      });
      let http = reqwest::Client::builder()
          .redirect(reqwest::redirect::Policy::none())
          .build()?;
      let response = http
          .post("https://auth.claude.com/v1/oauth/revoke")
          .json(&request)
          .timeout(Duration::from_secs(10))
          .send()
          .await?;
      let status = response.status();
      ensure!(
          status.is_success(),
          "Revoke failed: {status} {}",
          response.text().await?
      );

      let body: Value = response.json().await?;
      let revoked = &body["revoked_connection_ids"];
      println!("{revoked}");
      Ok(())
  }
  ```
</CodeGroup>

The response’s `revoked_connection_ids` lists the connections that the request ended. An empty list means that it found none to end: usually the connection had already ended, or the ID was unknown. This means that you can safely repeat a request that sends `connection_id`. To confirm, [check whether the customer is linked](https://platform.claude.com/docs/en/manage-claude/oauth-apps/linked-billing/manage-customers#check-a-links-status). To unlink through the Claude API instead, see [If you unlink through the Claude API](https://platform.claude.com/docs/en/manage-claude/oauth-apps/linked-billing/manage-customers#if-you-unlink-through-the-claude-api).

After you unlink, these things happen:

* The profile shows as **Unlinked**. Unlinking doesn’t delete it.
* The connection’s OAuth tokens stop working, so you can delete them from your secret store.
* New requests that bill the customer typically stop within about 10 seconds, whoever unlinked. Requests that are already running finish and are billed to the customer.
* A request that bills the customer gets [`403 user_profile_billing_not_authorized`](https://platform.claude.com/docs/en/manage-claude/oauth-apps/linked-billing/errors#user-profile-billing-not-authorized). One sent with the customer’s access token can get a [`401 authentication_error`](https://platform.claude.com/docs/en/manage-claude/oauth-apps/linked-billing/errors#authentication-error) instead.
* Anthropic emails the customer’s Admin and Billing members when you unlink from your back end by either route. It doesn’t email them when you unlink in the Console. See [which emails your customers get](https://platform.claude.com/docs/en/manage-claude/oauth-apps/linked-billing/what-your-customers-see#emails).

You can still serve the customer at your own cost with [`bill_to: "self"`](https://platform.claude.com/docs/en/manage-claude/oauth-apps/linked-billing/link-and-bill-a-customer#you-pay). Tell the customer yourself whenever you unlink them, because Anthropic doesn’t guarantee that an email is sent or delivered.

## Link a customer again

If the customer’s connection has ended (**Unlinked**), [send them to approve](https://platform.claude.com/docs/en/manage-claude/oauth-apps/linked-billing/link-and-bill-a-customer#send-them-to-approve) again with their existing user profile. There’s nothing to unlink, and a new profile would split their usage history.

While the connection is active, what you do depends on whether it has a refresh token, which it has if the customer approved `offline_access`:

* **The connection has no refresh token:** Don’t unlink. Send them to approve again with the same `scope`, which [gives you a new access token](https://platform.claude.com/docs/en/manage-claude/oauth-apps/linked-billing/link-and-bill-a-customer#if-a-customer-approves-again). If an access token leaked, [unlink the customer](https://platform.claude.com/docs/en/manage-claude/oauth-apps/linked-billing/manage-customers#unlink-a-customer) first, because approving again doesn’t revoke it.
* **The connection has a refresh token, even one that you lost:** Unlink the customer, then have them approve again, as the following steps describe.

When a customer’s connection has a refresh token, link the customer again in these cases:

* A refresh returned `invalid_grant`, or a failed refresh made you stop refreshing the customer. First, [rule out a suspension and a cause on your side](https://platform.claude.com/docs/en/manage-claude/oauth-apps/linked-billing/credential-for-each-customer#if-a-refresh-fails).
* You lost a refresh token, a refresh token leaked, or you lost the code exchange’s response.
* The refresh token is close to its 1-year expiry.
* You changed the operator service account, and you use this customer’s OAuth tokens.

Billing through the connection stops from the unlink until your new code exchange succeeds. First, agree on a time with a person who has the Admin or Billing role in the customer’s organization. Then:

1. If the profile shows as **Linked**, [unlink the customer](https://platform.claude.com/docs/en/manage-claude/oauth-apps/linked-billing/manage-customers#unlink-a-customer).
2. [Send the customer to approve](https://platform.claude.com/docs/en/manage-claude/oauth-apps/linked-billing/link-and-bill-a-customer#send-them-to-approve) again with their existing user profile and the same scope, which includes `offline_access`.
3. Store the new `connection_id` and the new OAuth tokens in place of the earlier ones. The profile then shows as **Linked** again.

## Move a customer to another organization

To bill a customer through a different Claude organization of theirs, unlink them and link them again. Until you unlink, the approval page offers only the organization that’s already linked. From the unlink until you exchange the code of an approval for the other organization, requests that bill the customer are refused.

Start when a person with the Admin or Billing role in the other organization is ready to approve. Then:

1. Unless the customer has already unlinked your app on their [Linked platforms](https://platform.claude.com/keys/linked-platforms) page, [unlink the customer](https://platform.claude.com/docs/en/manage-claude/oauth-apps/linked-billing/manage-customers#unlink-a-customer).
2. [Send them to approve](https://platform.claude.com/docs/en/manage-claude/oauth-apps/linked-billing/link-and-bill-a-customer#send-them-to-approve) again with the same user profile and scope, and have the person approve for the other organization.
3. Store the new `connection_id` in place of the earlier one, and store the new OAuth tokens if you use them. The profile then shows as **Linked** again, through the other organization.

The first organization’s spend cap for your app doesn’t carry over. For the cap that applies to the other organization, see [Spend caps in What your customers see](https://platform.claude.com/docs/en/manage-claude/oauth-apps/linked-billing/what-your-customers-see#spend-caps).

## Move a customer from their API key to Linked billing

Before you move a customer off their own API key, weigh two costs:

* **You pay for what can’t bill a customer:** [Message Batches](https://platform.claude.com/docs/en/build-with-claude/batch-processing), Claude Managed Agents, and billable code execution. An organization that Anthropic has [limited to billing customers](https://platform.claude.com/docs/en/manage-claude/oauth-apps/linked-billing#limited-to-billing-customers) can’t use these features.
* **The requests run in your organization:** Your rate limits and data terms apply. The customer’s zero data retention, business associate agreement (BAA), customer-managed encryption keys (CMEK), and IP allowlist don’t. See [Whose terms and limits apply](https://platform.claude.com/docs/en/manage-claude/oauth-apps/linked-billing#whose-data-terms-and-rate-limits-apply).

To move a customer:

1. [Link the customer](https://platform.claude.com/docs/en/manage-claude/oauth-apps/linked-billing/link-and-bill-a-customer), and store their `connection_id`.
2. Instead of their key, bill their requests as your operator service account, and set `bill_to: "user_profile"` in [`billing_policy`](https://platform.claude.com/docs/en/manage-claude/oauth-apps/linked-billing/link-and-bill-a-customer#bill-a-request).
3. Delete the stored API key, and tell the customer that you did.

Their requests then add to their profile’s **Requests** on your [User profiles](https://platform.claude.com/customers/user-profiles) page. They add nothing to **Your spend**.

## Decide how often to check whether customers are linked

A customer can unlink your app at any time on their [Linked platforms](https://platform.claude.com/keys/linked-platforms) page, and Anthropic doesn’t tell you. Decide when your product finds out:

* **When a request is refused:** Find [the cause of the refusal](https://platform.claude.com/docs/en/manage-claude/oauth-apps/linked-billing/errors#while-billing), and [check whether the customer is still linked](https://platform.claude.com/docs/en/manage-claude/oauth-apps/linked-billing/manage-customers#check-a-links-status).
* **Before you bill:** Check when the customer starts something in your product that bills them.
* **On a schedule:** Check every customer, and keep your product’s view of who’s linked up to date.

Checking more often shows an unlink sooner, at the cost of more requests.

## Technical details, rules, and special cases

The rest of this page covers the API details behind these tasks. It also covers special cases, such as a failed unlink.

### If you unlink through the Claude API

You can unlink through the Claude API’s unlink endpoint instead: send your app’s client ID in `oauth_app_id` to `POST /v1/user_profiles/{id}/unlink`. It ends the same connections as a revocation request with `user_profile_id`.

| Detail | Revocation request | Unlink endpoint |
| ----- | ----- | ----- |
| Host | `auth.claude.com` | `api.anthropic.com` |
| Authentication | Your app’s client authentication | Your operator service account |
| Beta header | None | `user-profiles-search-2026-08-30` |
| What it ends | One connection or every connection of your app on a profile | Every connection of your app on a profile |

In this sample, `ANTHROPIC_AUTH_TOKEN` holds your operator service account’s access token, as in [Check whether a customer is linked](https://platform.claude.com/docs/en/manage-claude/oauth-apps/linked-billing/manage-customers#check-a-links-status).

<CodeGroup exclude="shell:CLI, python, typescript, csharp, go, java, php, ruby">
  ```bash cURL
  curl https://api.anthropic.com/v1/user_profiles/uprof_01HV9Z/unlink \
    -H "authorization: Bearer $ANTHROPIC_AUTH_TOKEN" \
    -H "anthropic-version: 2026-10-21" \
    -H "anthropic-beta: user-profiles-search-2026-08-30" \
    -H "content-type: application/json" \
    -d '{"oauth_app_id": "clid_01ABcDeFgHiJkLmNoPqRsTuV"}'
  ```
</CodeGroup>

The response has `revoked_connection_ids`, which is empty if no connection was active.

### If the unlink endpoint returns a 503

A `503` from the unlink endpoint means that it might have ended only some of the connections. Send a revocation request for each `connection_id` that you had stored before the request that failed. That works at any time. It ends what’s left and doesn’t touch a connection the customer made since.

Repeating the unlink with backoff also works within a day of the first request, but it ends a connection the customer made since, too. After a day, a repeat can return a `200` with an empty list. That later repeat also doesn’t revoke what’s left of the connections that the failed request ended, so they can keep OAuth tokens or billing access.

### If a status check or the unlink endpoint refuses a request

| Status | Status check | Unlink endpoint |
| ----- | ----- | ----- |
| `400` | `oauth_app_id` isn’t in the form of a client ID, or the beta header is missing | `oauth_app_id` is missing or isn’t in the form of a client ID |
| `401` | The credential is missing or invalid, or its federation rule doesn’t grant `workspace:developer` | The same |
| `403` | The caller isn’t the operator service account of the app in `oauth_app_id`, or it uses a token of that account that’s limited to one session | The same |
| `404` | The user profile doesn’t exist | The user profile doesn’t exist, or the beta header is missing |
| `503` | Retry with backoff | See [If the unlink endpoint returns a 503](https://platform.claude.com/docs/en/manage-claude/oauth-apps/linked-billing/manage-customers#if-an-unlink-returns-a-503) |

The revocation request’s own errors are in [Errors from the revocation endpoint](https://platform.claude.com/docs/en/manage-claude/oauth-apps/endpoints-and-parameters#errors-from-the-revocation-endpoint).

### If you read usage from your back end

The [Usage and Cost Analytics API](https://platform.claude.com/docs/en/manage-claude/usage-cost-analytics-api) reports usage for each user profile. Like the Console, it counts both the requests that you pay for and those that your customer pays for.

Call it with an Admin API credential, such as an OAuth access token with the `org:admin` scope or an [Admin API key](https://platform.claude.com/docs/en/manage-claude/admin-api#authentication). Don’t use your operator service account: its federation rule grants `workspace:developer` by default, not `org:admin`. Don’t add `org:admin` to it, because that scope covers the whole Admin API.

To get one row for each user profile, call the [usage endpoint](https://platform.claude.com/docs/en/manage-claude/usage-cost-analytics-api#usage-endpoint) or the [cost endpoint](https://platform.claude.com/docs/en/manage-claude/usage-cost-analytics-api#cost-endpoint). Group by `user_profile_id` alone, and leave out `time_bucket_width`. Only a profile with usage in the time range gets a row. A row with a null `user_profile_id` holds usage that named no profile, and usage that’s metered outside requests, such as code execution container time.

On the cost endpoint, you can tell who paid from two fields:

| Field | A request you pay for | A request your customer pays for |
| ----- | ----- | ----- |
| `amount` | Its cost, the same measure as **Your spend** | 0 |
| `list_amount` | Its list price | Its list price |

The API has no field or filter for who paid. A row whose `amount` is 0 and whose `list_amount` is above 0 usually means that the customer paid for all of it. For how late the data can be, see [Data freshness](https://platform.claude.com/docs/en/manage-claude/usage-cost-analytics-api#data-freshness).

### For agents

* Treat a `connection_status` of `null` or a `type` that you don’t recognize as unknown.
* Treat a `last_revoked_reason.type` that you don’t recognize as `other`.

## Next steps

<CardGroup cols={1}>
  <Card title="Test and publish your app" icon="rocket" href="https://platform.claude.com/docs/en/manage-claude/oauth-apps/linked-billing/test-and-publish">
    Add test users, publish your app, and change or delete it
  </Card>
</CardGroup>