---
title: Set up your app for Linked billing
url: https://platform.claude.com/docs/en/manage-claude/oauth-apps/linked-billing/set-up-your-app
description: Register your product as an OAuth app in the Claude Console and give your back end an identity that can bill your customers with Linked billing.
featureMetadata:
  status: beta
  betaHeader: user-profiles-billing-2026-10-01
  supportedModels:
    - claude-fable-5-2
    - claude-mythos-5-2
    - claude-fable-5-1
    - claude-mythos-5-1
    - claude-fable-5
    - claude-mythos-5
    - claude-mythos-preview
    - claude-opus-5-6
    - claude-opus-5-5
    - claude-opus-5
    - claude-sonnet-5-6
    - claude-sonnet-5-5
    - claude-sonnet-5
    - claude-haiku-5-5
    - claude-haiku-4-5-20251001
    - claude-opus-4-8
    - claude-opus-4-7
    - claude-opus-4-6
    - claude-sonnet-4-6
    - claude-opus-4-5-20251101
  supportedPlatforms:
    Claude API:
      availability: beta
      note: Only requests that send `billing_policy` need the beta header.
---

<Warning>
  Claude Platform OAuth is a Beta Service: prerelease software provided under your agreement with Anthropic, such as the [Commercial Terms of Service](https://www.anthropic.com/legal/commercial-terms), and the [Service Specific Terms](https://www.anthropic.com/legal/service-specific-terms). Endpoints, parameters, and behavior can change during the beta. It might not be suitable for production use.
</Warning>

With [Linked billing](https://platform.claude.com/docs/en/manage-claude/oauth-apps/linked-billing), your customers pay for the Claude usage in your product through their own Claude organization. Before any customer can link, you set up your app once in the Claude Console.

When you’re done, your app has a client ID, [client authentication](https://platform.claude.com/docs/en/manage-claude/oauth-apps/linked-billing/set-up-your-app#set-up-client-authentication), an [operator service account](https://platform.claude.com/docs/en/manage-claude/oauth-apps/linked-billing/set-up-your-app#service-account), and a [default workspace](https://platform.claude.com/docs/en/manage-claude/oauth-apps/linked-billing/set-up-your-app#default-workspace). You’ve also chosen [whether to get refresh tokens](https://platform.claude.com/docs/en/manage-claude/oauth-apps/linked-billing/set-up-your-app#choose-whether-to-get-refresh-tokens). The end of the page covers changes to an app that customers already use.

## Before you begin

* **The Admin role:** You need the Admin role in your Claude organization for every step on this page.
* **An identity provider for your back end:** Your back end proves who it is with short-lived tokens from your own identity provider, through Workload Identity Federation.
* **An organization that Anthropic bills directly:** Your organization must pay Anthropic directly for its API usage, through prepaid credits or invoiced billing. An organization billed through a cloud marketplace can’t bill customers this way.

If your identity provider isn’t among the [identity providers](https://platform.claude.com/docs/en/manage-claude/workload-identity-federation#identity-providers), you can register any OpenID Connect provider as a [federation issuer](https://platform.claude.com/docs/en/manage-claude/workload-identity-federation#federation-issuers).

## Create the app

The app is your product’s registration with Anthropic. It ties your redirect URI, the address in your product that receives the browser after a customer approves, to a client ID.

1. On the [OAuth apps](https://platform.claude.com/customers/oauth-apps) page in the Console, click **Create**.

2. Enter your app’s name and redirect URI.

   * **Name:** Customers see it when they approve, so start it with your product’s name, as “Example Analytics for Claude” does. It can’t start with “Claude” or “Anthropic” or a look-alike, and it can’t put “official” next to either.
   * **Redirect URI:** The address must follow the [redirect URI rules](https://platform.claude.com/docs/en/manage-claude/oauth-apps/endpoints-and-parameters#redirect-uri-rules).

3. Under **What the app can do**, make sure that **Bill and link to organizations** is selected. This gives the app the `billing:attribution` scope, which lets it bill your customers.

4. Select the checkbox **I accept Linked Billing Terms on behalf of** your organization and click **Continue**. Those terms are the [Linked Billing Beta Terms](https://www.anthropic.com/legal/linked-billing-terms).

5. When the dialog box asks for client authentication, click **Skip for now**. On the **API authentication** screen, click **Skip for now** again. The Console creates the app, and you fill in the settings of both screens later on this page. Until then, the app’s page warns about what to set up next.

6. Copy the **Client ID** at the top of the app’s page. It starts with `clid_`. Every request to `auth.claude.com`, Anthropic’s authorization server, carries it, including the redirect that sends a customer to the approval page. The client ID is public.

7. On the **Appearance** tab, enter your homepage and click **Save changes**.

8. Upload your logo, a square PNG or JPEG file, 256 to 2,048 pixels a side and at most 2 MB. It saves at once. Without a logo, customers see your app’s initials.

A new app starts in testing. Until it’s live, only people on its **Test users** list can link it: see [Publish the app](https://platform.claude.com/docs/en/manage-claude/oauth-apps/linked-billing/test-and-publish#publish-the-app).

## Set up client authentication

Your back end proves that a request to `auth.claude.com` comes from your app by sending a client assertion. A client assertion is a short-lived JWT that your identity provider issues to your back end. To set up client authentication, follow these steps:

<Steps>
  <Step title="Select your identity provider">
    On the app’s **Client authentication** tab, select your **Identity provider**, the issuer that signs your back end’s tokens, such as AWS, Google Cloud, or Kubernetes. To add one, click **Register a new issuer**, fill it in, and click **Register**, or see [Workload Identity Federation](https://platform.claude.com/docs/en/manage-claude/workload-identity-federation).
  </Step>

  <Step title="Set which tokens match">
    Set a **Subject pattern** that your back end’s tokens match in their `sub` claim, or set claim conditions under **Advanced match options**. `auth.claude.com` accepts any token from your identity provider that matches them, so make them as narrow as your back end allows. For the pattern’s syntax, see [Rule matching semantics](https://platform.claude.com/docs/en/manage-claude/wif-reference#rule-matching-semantics).
  </Step>

  <Step title="Save the settings">
    Click **Save**. The tab then displays the **Expected audience**.
  </Step>

  <Step title="Issue client assertions">
    Have your identity provider issue your back end’s client assertions with exactly that audience in their `aud` claim. Keep their lifetime short, within your issuer’s [maximum lifetime](https://platform.claude.com/docs/en/manage-claude/wif-reference#jwt-verification), 1 hour by default: anyone who intercepts a client assertion can use it until it expires.
  </Step>
</Steps>

For every claim that a client assertion must contain, see [Client assertion claims](https://platform.claude.com/docs/en/manage-claude/oauth-apps/endpoints-and-parameters#client-assertion-claims).

## Give your back end an identity

Your back end calls the Claude API as a service account, which is a non-human account in your Claude organization. The one that you choose as the app’s operator is the only account that can bill your linked customers. It bills in one of two ways:

* With its own credential, naming a customer’s [user profile](https://platform.claude.com/docs/en/manage-claude/user-profiles)
* Through a customer’s [own OAuth access token](https://platform.claude.com/docs/en/manage-claude/oauth-apps/linked-billing/credential-for-each-customer), which counts as that account and can bill only that customer

### Choose the operator service account

The service account authenticates with its own federation rule, which is separate from client authentication. Client authentication proves that a request to `auth.claude.com` comes from your app. The federation rule lets your back end call the Claude API as the service account.

1. [Create a service account and its federation rule](https://platform.claude.com/docs/en/manage-claude/workload-identity-federation#set-up-federation).

   * **An account of its own:** Use a service account that isn’t the operator of another app, because each app needs its own.
   * **The rule’s scope:** Keep the default scope, `workspace:developer`, which your back end needs to create user profiles, check whether customers are linked, and unlink them. Don’t add `org:admin`, which covers the whole Admin API.
   * **The rule’s audience:** If you leave it blank, it usually differs from your app’s **Expected audience**, so you need two JWTs: see [when the two audiences differ](https://platform.claude.com/docs/en/manage-claude/oauth-apps/linked-billing/link-and-bill-a-customer#if-the-audiences-differ).

2. On the app’s **Client authentication** tab, under **Operator service account**, select the service account and click **Save**.

<Warning>
  Once customers are linked, changing or archiving the operator service account can stop some or all billing as your app.
</Warning>

A change stops customers’ OAuth tokens from billing, and an archive stops all billing as your app. To recover from either, see [If you change the service account](https://platform.claude.com/docs/en/manage-claude/oauth-apps/linked-billing/set-up-your-app#if-you-change-the-service-account).

### Choose the default workspace

Requests that use a customer’s own access token run in one workspace of your organization, the app’s default workspace. Every new app needs one, even if you never use those tokens. In the last step of linking, your back end exchanges a one-time code for a connection to the customer’s organization. Without a default workspace, that exchange fails with `unauthorized_client`. That refusal doesn’t use up the code, so you can set the workspace and send the same code again within its 5 minutes.

The setting appears once an operator service account is saved:

1. On the app’s **Client authentication** tab, under the operator service account, find **Default workspace for platform auth mode OAuth tokens** (the app’s `connection_token_workspace_id` setting) and click **Choose workspace**.
2. Select a workspace that isn’t archived and that the service account is a member of, and click **Save**. Every service account is a member of your organization’s built-in workspace named **Default**, so you can always select that one.

<Warning>
  Once a customer is linked, don’t archive the app’s default workspace: archiving revokes every OAuth token that runs in it, and it can’t be undone.
</Warning>

To use another workspace, follow [If you move to another workspace](https://platform.claude.com/docs/en/manage-claude/oauth-apps/linked-billing/set-up-your-app#if-you-move-to-another-workspace).

## Choose whether to get refresh tokens

Each connection gives you an access token for its customer, which can bill only that customer and expires within 1 hour. A refresh token gets new access tokens without asking the customer again. What decides is how your back end bills:

* **Only with the operator service account’s own credential:** Leave **Offline access** off.
* **With customers’ own access tokens:** Turn on **Offline access**. You bill this way if code that you don’t fully control calls Claude for a customer, such as an agent in a sandbox. You also bill this way if you want every billed request to use the customer’s own access token.

To get refresh tokens, go to the app’s **Permissions** tab and turn on **Offline access**, which lets you ask for the `offline_access` scope. Then, ask for `billing:attribution offline_access` when you [send each customer to approve](https://platform.claude.com/docs/en/manage-claude/oauth-apps/linked-billing/link-and-bill-a-customer#send-them-to-approve). Turn it on before your customers link. If you turn it on later, each linked customer must [approve again](https://platform.claude.com/docs/en/manage-claude/oauth-apps/linked-billing/set-up-your-app#implementation-details) to give you a refresh token. You don’t unlink them first.

If the **Permissions** tab also lists the deprecated scope `org:billing_attribution`, removing it can’t be undone: see [If you still use the deprecated scope](https://platform.claude.com/docs/en/manage-claude/oauth-apps/linked-billing/set-up-your-app#if-you-still-use-the-deprecated-scope).

## Check the result

On the app’s page in the Console, check these:

* The page displays no warning that the app can’t authenticate.
* The **Client authentication** tab displays your identity provider and its **Expected audience**.
* The same tab displays your operator service account and the app’s default workspace.
* The **Permissions** tab displays `billing:attribution` turned on under **Billing**.
* If you chose refresh tokens, the **Permissions** tab also displays **Offline access** turned on.

A saved change can take a few minutes to reach `auth.claude.com`. Wait a few minutes after your last change before you link a customer.

## Decide whether to use a separate test app

A new app starts in testing, so you can try linking with your production app and its test users. You can also register a separate app for testing. Each app has its own connections, test users, status, and operator service account.

<Warning>
  Keep Linked billing on one production app for as long as you offer it: a customer’s connection works only with the app that they linked.
</Warning>

## Rules and special cases

These cases come up when you change an app that customers already use or when your app still uses the deprecated scope. Two terms recur:

* **Approve again:** Send the customer through the same approval as when they first linked. Use their existing user profile, and don’t unlink them first.
* **Link again:** Follow [Link a customer again](https://platform.claude.com/docs/en/manage-claude/oauth-apps/linked-billing/manage-customers#link-a-customer-again), which covers each case.

### If you change scopes

To give a linked customer a refresh token:

1. Turn on **Offline access** on the **Permissions** tab.
2. Have the customer approve again, asking for the scopes `billing:attribution offline_access`.
3. Replace the stored connection ID with the new one that the code exchange returns.

If a pushed authorization request asks for a scope the app doesn’t have, `auth.claude.com` refuses it with `invalid_scope`. It also refuses one sent in the few minutes after you change the app’s scopes, before the change reaches it: wait and send it again.

### If you change the service account

After you change or archive the operator service account, `auth.claude.com` refuses every refresh of a working token with `unauthorized_client`. A token that was already revoked or has expired gets `invalid_grant` after a change and can get either error after an archive.

**If you changed it:**

| Request | Result |
| ----- | ----- |
| With a customer’s access token that you hold or as the earlier service account | Stops billing customers shortly after the change |
| As the new operator service account | Can still bill your linked customers unless you [turned off operator-only authentication](https://platform.claude.com/docs/en/manage-claude/oauth-apps/linked-billing/credential-for-each-customer#turn-off-operator-only-authentication), which lets only customers’ own access tokens bill |

To recover, make sure that your back end authenticates as the new operator service account. The account must be a member of the app’s default workspace. Then, link again each customer whose tokens you use. Customers whom you bill only as the operator service account need nothing more.

**If you archived it:** Nothing can bill as your app, and `auth.claude.com` refuses every code exchange, until the app has a new operator service account. The Console says that the service account no longer exists and displays a **Delete app** button, but you don’t need to delete the app. If the app’s default workspace is archived too, the Console can’t select a new service account: contact [Anthropic support](https://support.claude.com/en/articles/9015913-how-to-get-support).

A person with the Admin or Billing role at each customer has to link again, so agree on a time with them first. Then:

1. [Unlink each linked customer in the Console](https://platform.claude.com/docs/en/manage-claude/oauth-apps/linked-billing/manage-customers#unlink-a-customer). The unlink endpoint can’t do this, because it needs the archived account.
2. Create [another operator service account](https://platform.claude.com/docs/en/manage-claude/oauth-apps/linked-billing/set-up-your-app#service-account) and its federation rule. It must be a member of the app’s default workspace.
3. On the app’s **Client authentication** tab, click **Change** under **Operator service account**. Select the new service account and click **Change service account**.
4. Make sure that your back end authenticates as the new service account, and wait a few minutes.
5. Have each customer link again with their existing user profile, and store the new connection ID and OAuth tokens in place of the earlier ones.

### If you move to another workspace

Requests with a customer’s own access token run in the app’s default workspace. To move to another one, follow these steps in order. Don’t archive the earlier workspace before step 6: archiving revokes its customers’ OAuth tokens.

1. Make sure that the operator service account is a member of the new workspace.
2. On the app’s **Client authentication** tab, click **Change workspace**, select the new workspace, and click **Save**.
3. Wait a few minutes for the change to reach `auth.claude.com`. A refresh during the wait can return tokens that still run in the earlier workspace.
4. Refresh the OAuth tokens of every customer who has a refresh token.
5. Have each customer without a refresh token approve again with the same scope.
6. If you no longer need the earlier workspace, archive it.

If you archived the earlier workspace too soon, stop refreshing its customers at once. What happens next:

| When | Customer with a refresh token | Customer without one |
| ----- | ----- | ----- |
| Before you choose a new default workspace | Refreshes get `invalid_grant` | The access token stops working within a few minutes |
| After you choose one | A refresh ends the connection | Stays linked |

Once you choose a new default workspace, link again each customer who had a refresh token, and have each customer without one approve again.

### If you still use the deprecated scope

An app created before `billing:attribution` existed can have the deprecated scope `org:billing_attribution`. A customer who approved only that scope gets no token of their own, so you bill them only as the operator service account:

* The code exchange returns an `access_token`, but it isn’t a customer’s own access token. Don’t use it as one.
* Billing them stops when their connection ends or when you [turn off operator-only authentication](https://platform.claude.com/docs/en/manage-claude/oauth-apps/linked-billing/credential-for-each-customer#turn-off-operator-only-authentication).

Two rules apply to the deprecated scope:

* **Send it alone:** With `billing:attribution` or `offline_access`, a pushed authorization request gets `invalid_scope`.
* **Removing it is final:** If you remove `org:billing_attribution` on the **Permissions** tab, you can’t add it back.

To give such a customer their own tokens:

1. On the app’s **Permissions** tab, turn on `billing:attribution` under **Billing** and turn on **Offline access**.
2. Make sure that the app has a [default workspace](https://platform.claude.com/docs/en/manage-claude/oauth-apps/linked-billing/set-up-your-app#default-workspace).
3. Have the customer approve again, asking for `billing:attribution offline_access`.

## Next steps

<CardGroup cols={1}>
  <Card title="Link your Claude organization button" icon="link" href="https://platform.claude.com/docs/en/manage-claude/oauth-apps/buttons#linked-billing">
    The button that sends a customer from your product to approve your app
  </Card>
</CardGroup>