---
title: Test and publish your app
url: https://platform.claude.com/docs/en/manage-claude/oauth-apps/linked-billing/test-and-publish
description: Add test users, publish your Linked billing app so that any eligible customer can link it, and change the app once customers depend on it.
featureMetadata:
  status: beta
  betaHeader: user-profiles-billing-2026-10-01
  supportedModels:
    - claude-fable-5-2
    - claude-mythos-5-2
    - claude-fable-5-1
    - claude-mythos-5-1
    - claude-fable-5
    - claude-mythos-5
    - claude-mythos-preview
    - claude-opus-5-6
    - claude-opus-5-5
    - claude-opus-5
    - claude-sonnet-5-6
    - claude-sonnet-5-5
    - claude-sonnet-5
    - claude-haiku-5-5
    - claude-haiku-4-5-20251001
    - claude-opus-4-8
    - claude-opus-4-7
    - claude-opus-4-6
    - claude-sonnet-4-6
    - claude-opus-4-5-20251101
  supportedPlatforms:
    Claude API:
      availability: beta
      note: Only requests that send `billing_policy` need the beta header.
---

<Warning>
  Claude Platform OAuth is a Beta Service: prerelease software provided under your agreement with Anthropic, such as the [Commercial Terms of Service](https://www.anthropic.com/legal/commercial-terms), and the [Service Specific Terms](https://www.anthropic.com/legal/service-specific-terms). Endpoints, parameters, and behavior can change during the beta. It might not be suitable for production use.
</Warning>

A new [Linked billing](https://platform.claude.com/docs/en/manage-claude/oauth-apps/linked-billing) app starts in testing, where only the [test users](https://platform.claude.com/docs/en/manage-claude/oauth-apps/linked-billing/test-and-publish#manage-test-users) you name can link their organizations to it. To open it to your customers, you prove your domain and [publish the app](https://platform.claude.com/docs/en/manage-claude/oauth-apps/linked-billing/test-and-publish#publish-the-app), and Anthropic reviews it. This page also covers how the [spend cap works while you test](https://platform.claude.com/docs/en/manage-claude/oauth-apps/linked-billing/test-and-publish#caps-while-testing) and how to change or delete the app.

The [OAuth apps](https://platform.claude.com/customers/oauth-apps) page in the Claude Console displays each app’s status:

| Status | What it means |
| ----- | ----- |
| **Testing** | You haven’t published the app |
| **In review** | Anthropic is reviewing the app or a change to it |
| **Not approved** | Anthropic reviewed the app or the change and didn’t approve it |
| **Active** | The app is live: any [eligible customer](https://platform.claude.com/docs/en/manage-claude/oauth-apps/linked-billing#eligible-customers) can link to it |

If Anthropic invoices your organization for its API usage, your app skips the review: see [If your organization has invoiced billing](https://platform.claude.com/docs/en/manage-claude/oauth-apps/linked-billing/test-and-publish#with-invoiced-billing).

## Before you begin

You need the Admin role in your organization and an app that’s [set up for Linked billing](https://platform.claude.com/docs/en/manage-claude/oauth-apps/linked-billing/set-up-your-app).

## Manage test users

Until your app is live, its **Who can link** setting reads **Test users only**, and you can’t change it. Only the people on its **Test users** list can link their organizations to it, and each app has its own list. The approval page refuses anyone else, and if they go back to your app, your app receives [`access_denied`](https://platform.claude.com/docs/en/manage-claude/oauth-apps/linked-billing/errors#access-denied). Each person who links while the app isn’t live must set a monthly spend cap of $50 USD or less: see [Caps while testing](https://platform.claude.com/docs/en/manage-claude/oauth-apps/linked-billing/test-and-publish#caps-while-testing).

### Add test users

Testing uses real money: Anthropic charges each test user’s organization for the requests that you bill to it, as for any customer. A test user [links an organization](https://platform.claude.com/docs/en/manage-claude/oauth-apps/linked-billing/link-and-bill-a-customer) where they have the Admin or Billing role. Until the app is live, that can be the organization that owns the app. To test the app yourself, see [what a test customer needs](https://platform.claude.com/docs/en/manage-claude/oauth-apps/linked-billing/link-and-bill-a-customer#before-you-begin).

To add test users, follow these steps:

1. Open the app from the [OAuth apps](https://platform.claude.com/customers/oauth-apps) page in the Console.
2. On the **Settings** tab, find the **Test users** list under **Who can link**.
3. Enter the email address of a test user’s Claude account and click **Add**. Repeat for each test user.
4. Click **Save changes**.

The list has these rules:

* It holds up to 10 people.
* An address must match the account’s address exactly, but letter case doesn’t matter. `name+test@example.com` is a different address from `name@example.com`.

If Anthropic has [limited your organization to billing customers](https://platform.claude.com/docs/en/manage-claude/oauth-apps/linked-billing#limited-to-billing-customers), a link to the organization that owns the app works only in the **Testing** status. After you publish the app, requests billed through that link get [`linked_billing_required`](https://platform.claude.com/docs/en/manage-claude/oauth-apps/linked-billing/errors#linked-billing-required).

### Remove a test user

<Warning>
  Removing a test user ends every connection to your app that they approved.
</Warning>

During a live app’s change review, that can include a connection to a customer’s organization. New requests that bill those organizations typically stop within about 10 seconds and are refused with [`user_profile_billing_not_authorized`](https://platform.claude.com/docs/en/manage-claude/oauth-apps/linked-billing/errors#user-profile-billing-not-authorized). A request with an ended connection’s access token can get a [`401 authentication_error`](https://platform.claude.com/docs/en/manage-claude/oauth-apps/linked-billing/errors#authentication-error) instead. To remove someone:

1. If the **Settings** tab has unsaved changes, click **Save changes** or **Discard**. The Console doesn’t let you remove a saved test user until you do.
2. Remove the person’s address from the **Test users** list.
3. When the Console asks, click **Remove**. You don’t need to click **Save changes**.

## Publish the app

Publishing can ask you to add a DNS record that proves you control your app’s domain. A DNS change can take up to 48 hours to take effect, so start well before you need the app to be live. To set the homepage and get the record early, use the **Prove your domain** step in the checklist on the app’s page.

Before you publish, check the homepage:

* It’s set in that step or on the **Appearance** tab.
* It’s on a domain of your own. A hosting service’s shared domain doesn’t qualify.
* You can change the DNS records of its domain, unless your organization has already proven it.

Check these things too:

* [Client authentication](https://platform.claude.com/docs/en/manage-claude/oauth-apps/linked-billing/set-up-your-app#set-up-client-authentication) is set up. You can’t publish until it is.
* Each redirect URI is on the homepage’s hostname, without a leading `www.`, or a subdomain of it. For the exceptions, see [Domain rules](https://platform.claude.com/docs/en/manage-claude/oauth-apps/linked-billing/test-and-publish#domain-rules).

When you publish, a dialog box might ask you to accept the [Linked Billing Beta Terms](https://www.anthropic.com/legal/linked-billing-terms), which it calls the Linked Billing Terms. To publish the app, follow these steps:

<Steps>
  <Step title="Start the submission">
    Save any unsaved changes on the app’s tabs because the Console doesn’t let you publish until you do. Then, click **Submit for review** on the app’s page.
  </Step>

  <Step title="Prove your domain">
    If the dialog box displays **Prove your domain**, add the TXT record that it gives you where you manage your domain’s DNS. Then, click **Check**. When the domain reads **Proven**, click **Continue**.
  </Step>

  <Step title="Choose whether to include connectors">
    If the dialog box displays **Include your connectors**, see [Submit connectors with the app’s review](https://platform.claude.com/docs/en/manage-claude/oauth-apps/sign-in-from-your-connector-test#include-connectors) before you select any.
  </Step>

  <Step title="Submit the app">
    If the dialog box displays a checkbox to accept terms, select it. Then, click **Submit for review**.
  </Step>
</Steps>

If the domain doesn’t read **Proven**, see [If you can’t prove the domain](https://platform.claude.com/docs/en/manage-claude/oauth-apps/linked-billing/test-and-publish#if-you-cant-prove-the-domain).

After you submit, the app’s status is **In review**. During the review and after a **Not approved** result, your test users keep their connections, and you can still add and remove test users. When the review ends, the app’s page displays the result, and Anthropic usually emails it to the person who published the app:

* **Approved:** The app is live, and its status on the OAuth apps page reads **Active**. **Who can link** reads **Any Claude user**, the Console hides the **Test users** list, and test users’ connections stay.
* **Not approved:** You can’t publish the app again yourself: see [If the app isn’t approved](https://platform.claude.com/docs/en/manage-claude/oauth-apps/linked-billing/test-and-publish#if-the-app-isnt-approved).

With invoiced billing, Anthropic doesn’t review your app: see [If your organization has invoiced billing](https://platform.claude.com/docs/en/manage-claude/oauth-apps/linked-billing/test-and-publish#with-invoiced-billing).

## Change a live app

<Warning>
  Changing a live app’s name, logo, homepage, or redirect URIs limits new connections to test users until Anthropic approves the change.
</Warning>

Until Anthropic approves the change:

* Customers who already linked stay linked, and the requests that you bill to them keep working.
* A customer who unlinks can link again only through a person on the **Test users** list.
* A change to a cap follows [Caps while testing](https://platform.claude.com/docs/en/manage-claude/oauth-apps/linked-billing/test-and-publish#caps-while-testing).

If Anthropic rejects the change, the limit stays: see [If the app isn’t approved](https://platform.claude.com/docs/en/manage-claude/oauth-apps/linked-billing/test-and-publish#if-the-app-isnt-approved). For the rest of the rules, see [While a change is in review or not approved](https://platform.claude.com/docs/en/manage-claude/oauth-apps/linked-billing/test-and-publish#while-a-change-is-in-review).

A change takes effect as soon as the Console saves it, so customers see it before the review ends. Changes to the app’s permissions or client authentication don’t start a review, and with [invoiced billing](https://platform.claude.com/docs/en/manage-claude/oauth-apps/linked-billing/test-and-publish#with-invoiced-billing), no change does.

To change the name, homepage, or redirect URIs:

1. Change the app on its **Appearance** tab (name and homepage) or its **Settings** tab (redirect URIs).
2. Click **Save changes**. A dialog box opens before anything is saved.
3. If the dialog box displays **Prove your domain**, prove each domain that it names, one at a time. For each, add its DNS TXT record, click **Check**, and when it reads **Proven**, click **Next domain** or **Continue**. For which domains it names, see [Domain rules](https://platform.claude.com/docs/en/manage-claude/oauth-apps/linked-billing/test-and-publish#domain-rules).
4. Click **Save and send**, which saves the change and sends it to review.

To change the logo, upload or remove it on the **Appearance** tab, then click **Send to review** in the dialog box that opens. If you cancel, the logo doesn’t change.

While Anthropic reviews the change, the app’s status reads **In review**. When the review ends, Anthropic usually emails the result to the person who saved the change.

## Change an app in testing or in review

Follow this section while the app’s status is **Testing**, **In review**, or **Not approved**. That includes a live app whose change is in review. Change the app on its **Appearance** tab (name, logo, and homepage) or its **Settings** tab (redirect URIs), then click **Save changes**. A logo change saves when you upload or remove the logo.

No dialog box asks you to confirm, and the status doesn’t change. During a review, the change replaces what Anthropic reviews with the app as you edited it.

The Console checks an app in testing for proven domains only when you publish. While the status is **In review**, the homepage and every redirect URI that isn’t local must already be on proven domains of your organization. Otherwise, the Console refuses the change and doesn’t ask you to prove a domain. To move to a domain that isn’t proven, wait until the review ends.

## Delete the app

<Warning>
  Deleting an app unlinks every customer and can’t be undone.
</Warning>

Requests that bill a customer are refused, every OAuth token is revoked, and the client ID stops working. Anthropic doesn’t email your customers, so tell them first. To delete the app:

1. On the app’s **Settings** tab, save or discard any unsaved changes.
2. Under **Danger zone**, click **Delete app** and confirm with **Delete app**. The app’s row menu on the [OAuth apps](https://platform.claude.com/customers/oauth-apps) page also has **Delete**.

To offer Linked billing again, create a new app, and have each customer link it. The new app starts in testing with a new client ID, and customers’ spend caps don’t carry over.

## Rules and special cases

The rest of this page covers the rules behind publishing and changing an app. It also covers cases such as a domain that won’t prove.

### Domain rules

A domain is a hostname without a leading `www.`, so a homepage at `https://www.example.com` has the domain `example.com`. Your app’s domain is the domain of its homepage. A proven domain covers itself and its subdomains, and it stays proven.

* **Local redirect URIs:** Redirect URIs on `localhost`, `127.0.0.1`, or `[::1]` don’t have to be on the homepage’s domain.
* **Sibling subdomains:** A homepage on `app.example.com` doesn’t cover a redirect URI on `auth.example.com`. Put the homepage on `example.com` to cover both.
* **Domains your organization has already proven:** If they cover the homepage and every redirect URI that isn’t local, publishing skips **Prove your domain**. The redirect URIs then don’t have to be on the homepage’s domain.

When you change a live app, the Console asks you to prove a domain only if you changed the homepage or a redirect URI. It then checks every domain of the app, changed or not, and names each one that no proven domain of your organization covers. After such a change, redirect URIs can be on domains other than the homepage’s, if your organization proves each one. The Console doesn’t check local redirect URIs, but changing one still sends the app to review.

### If you can’t prove the domain

* **The domain still reads Not proven:** The DNS change hasn’t taken effect. Close the dialog box and come back later. If you were publishing, click **Publish app** again. If you were changing a live app, make the same edit again: the Console gives you the same record until it expires.
* **Check says that the record has expired:** A record works for 30 days from when the Console first displays it. Click **Get a new record** and add the new record.
* **The dialog box displays a message in place of a record:** The message might say, for example, that your organization already has 20 domain names. You can’t continue until that’s resolved. For help, contact [Anthropic support](https://support.claude.com/en/articles/9015913-how-to-get-support).

### If the app isn’t approved

You can’t publish the app again yourself, and a change doesn’t start a new review. To ask for another review, contact [Anthropic support](https://support.claude.com/en/articles/9015913-how-to-get-support). After a rejected change to a live app, the change stays in effect, and new connections stay limited to your test users.

### While a change is in review or not approved

From when you send a live app’s change to review until Anthropic approves it:

* **New connections:** **Who can link** goes back to **Test users only**. The Console displays the **Test users** list again with the people who were on it before.
* **Test users:** You can add and remove people.
* **Caps already set:** A linked organization keeps its cap setting, even above $50 USD or with no cap.

When the review ends, one of these happens:

* **Approved:** The app is live again. Any eligible customer can link, the Console hides the **Test users** list, and the testing cap rules stop.
* **Not approved:** The status changes to **Not approved**, and these rules still apply.

### Caps while testing

A customer’s spend cap for your app limits what you can bill them each month. The approval page calls it a monthly spend limit. These rules apply to the person who links and to the customer’s Admin and Billing members in the Console:

| Cap setting | While the app is in testing, in review, or not approved | While it’s live |
| ----- | ----- | ----- |
| A spend cap on the approval page | Required, $50 USD or less | Optional |
| The amount field on the approval page | Starts at $50 USD | Starts empty |
| **Continue without a limit** | Not offered | Offered |
| Removing the cap in the Console | Not possible | Possible |
| The largest cap they can set | $50 USD | No practical maximum |

Once the app is live, a cap that a customer saved while it was in testing stays in place. The customer can then raise or remove it. For the other rules on caps, see [Spend caps in What your customers see](https://platform.claude.com/docs/en/manage-claude/oauth-apps/linked-billing/what-your-customers-see#spend-caps).

### If your organization has invoiced billing

With invoiced billing, Anthropic invoices your organization for its API usage, and your organization doesn’t buy prepaid credits. Your app still starts in testing, and the rules for test users and caps still apply. After that, three things differ:

* To publish, click **Publish app** and then click **Publish app** in the dialog box. Anthropic doesn’t review the app, so it’s live as soon as you publish it.
* You prove no domain, and the app needs no homepage to publish. The rule for redirect URIs doesn’t apply. Client authentication still has to be set up first.
* A change to the live app saves when you click **Save changes** or when you upload or remove a logo. No domain check, confirmation, or review follows.

## Next steps

<CardGroup cols={2}>
  <Card title="Manage linked customers" icon="list" href="https://platform.claude.com/docs/en/manage-claude/oauth-apps/linked-billing/manage-customers">
    See usage, check whether a customer is linked, and unlink or link them again
  </Card>

  <Card title="Use a separate credential for each customer" icon="lock" href="https://platform.claude.com/docs/en/manage-claude/oauth-apps/linked-billing/credential-for-each-customer">
    Limit a credential to one customer, for single-tenant products and sandboxes
  </Card>
</CardGroup>