---
title: Use a separate credential for each customer
url: https://platform.claude.com/docs/en/manage-claude/oauth-apps/linked-billing/credential-for-each-customer
description: Call Claude with each customer's own OAuth access token, so that code you don't fully control can bill only that customer.
---

<Warning>
  Claude Platform OAuth is a Beta Service: prerelease software provided under your agreement with Anthropic, such as the [Commercial Terms of Service](https://www.anthropic.com/legal/commercial-terms), and the [Service Specific Terms](https://www.anthropic.com/legal/service-specific-terms). Endpoints, parameters, and behavior can change during the beta. It might not be suitable for production use.
</Warning>

Each customer you link with [Linked billing](https://platform.claude.com/docs/en/manage-claude/oauth-apps/linked-billing) comes with their own credential: an OAuth access token that can bill only that customer. Use it when code that you don’t fully control calls Claude for one customer, for example in an agent’s sandbox or a single-tenant deployment. A bug or a leak in that code can then bill only that customer.

If every request that bills a customer comes from your own back end, you don’t need these credentials. [Bill customers as your operator service account](https://platform.claude.com/docs/en/manage-claude/oauth-apps/linked-billing/link-and-bill-a-customer#bill-a-request), and skip this page.

## Before you begin

* **The customer’s OAuth tokens and connection ID:** The code exchange returned them when you [linked the customer](https://platform.claude.com/docs/en/manage-claude/oauth-apps/linked-billing/link-and-bill-a-customer#save-the-connection-and-its-tokens). A connection is the record that ties the customer’s Claude organization to one of your [user profiles](https://platform.claude.com/docs/en/manage-claude/user-profiles).
* **A refresh token:** [**Offline access**](https://platform.claude.com/docs/en/manage-claude/oauth-apps/linked-billing/set-up-your-app#choose-whether-to-get-refresh-tokens) is on for your app, and the customer approved `billing:attribution offline_access`. A customer who approved without `offline_access` gets a refresh token by [approving again](https://platform.claude.com/docs/en/manage-claude/oauth-apps/linked-billing/link-and-bill-a-customer#if-a-customer-approves-again), which replaces their connection without an unlink.
* **For the refresh samples:** A client assertion: a JWT from your identity provider for your app’s **Expected audience**, set up as your app’s [client authentication](https://platform.claude.com/docs/en/manage-claude/oauth-apps/linked-billing/set-up-your-app#set-up-client-authentication). The samples read it from the file that the `CLIENT_ASSERTION_FILE` environment variable names or from the `CLIENT_ASSERTION` shell variable.

## Keep the OAuth tokens secret

Store each customer’s access token, refresh token, and their expiry times in a secret store that only the refreshing service can read. Anyone who holds an access token can bill that customer until the token expires. If a token leaks, [unlink the customer](https://platform.claude.com/docs/en/manage-claude/oauth-apps/linked-billing/manage-customers#unlink-a-customer) first, then link them again. If you lose a refresh token, [link the customer again](https://platform.claude.com/docs/en/manage-claude/oauth-apps/linked-billing/manage-customers#link-a-customer-again).

## Call Claude with a customer’s access token

Send the customer’s access token in place of your operator service account’s credential:

* **In the Anthropic SDK:** Pass the customer’s access token as the client’s authentication token when you build the client.
* **In the `ant` CLI:** Set `ANTHROPIC_AUTH_TOKEN` to the token for the command.
* **In an HTTP request:** Send it as a bearer token in the `Authorization` header. Don’t send an `x-api-key` header.

<Warning>
  Unset `ANTHROPIC_API_KEY` wherever you use a customer’s access token: some clients send the key instead, and Anthropic can bill you.
</Warning>

Those clients are the `ant` CLI and an SDK client that reads the token from `ANTHROPIC_AUTH_TOKEN`. For the reason and a guard against it, see [If an API key can reach the process](https://platform.claude.com/docs/en/manage-claude/oauth-apps/linked-billing/credential-for-each-customer#if-an-api-key-can-reach-the-process). If your lookup finds no token for the customer, stop before you build the client. Given a null token, the SDK might fall back to your own credential and bill you.

<CodeGroup>
  ```bash cURL
  curl https://api.anthropic.com/v1/messages \
    -H "authorization: Bearer $CUSTOMER_ACCESS_TOKEN" \
    -H "anthropic-version: 2026-10-21" \
    -H "content-type: application/json" \
    -d '{
      "model": "claude-opus-5-6",
      "max_tokens": 1024,
      "messages": [{"role": "user", "content": "Hello, Claude"}]
    }'
  ```

  ```bash CLI
  ANTHROPIC_AUTH_TOKEN="$CUSTOMER_ACCESS_TOKEN" ant messages create \
    --model claude-opus-5-6 \
    --max-tokens 1024 \
    --message '{role: user, content: "Hello, Claude"}'
  ```

  ```python Python
  client = anthropic.Anthropic(auth_token=customer_access_token)

  message = client.messages.create(
      model="claude-opus-5-6",
      max_tokens=1024,
      messages=[{"role": "user", "content": "Hello, Claude"}],
  )

  for block in message.content:
      if block.type == "text":
          print(block.text)
  ```

  ```typescript TypeScript
  const client = new Anthropic({ authToken: customerAccessToken });

  const message = await client.messages.create({
    model: "claude-opus-5-6",
    max_tokens: 1024,
    messages: [{ role: "user", content: "Hello, Claude" }]
  });

  for (const block of message.content) {
    if (block.type === "text") {
      console.log(block.text);
    }
  }
  ```

  ```csharp C#
  AnthropicClient client = new() { AuthToken = customerAccessToken };

  var message = await client.Messages.Create(
      new MessageCreateParams
      {
          Model = Model.ClaudeOpus5_6,
          MaxTokens = 1024,
          Messages = [new UserMessageParam { Content = "Hello, Claude" }],
      }
  );

  foreach (var block in message.Content)
  {
      if (block.TryPickText(out var textBlock))
      {
          Console.WriteLine(textBlock.Text);
      }
  }
  ```

  ```go Go
  client := anthropic.NewClient(option.WithAuthToken(customerAccessToken))

  message, err := client.Messages.New(context.Background(), anthropic.MessageNewParams{
  	Model:     anthropic.ModelClaudeOpus5_6,
  	MaxTokens: 1024,
  	Messages: []anthropic.MessageParam{
  		anthropic.NewUserMessage(anthropic.NewTextBlock("Hello, Claude")),
  	},
  })
  if err != nil {
  	log.Fatal(err)
  }

  for _, block := range message.Content {
  	if textBlock, ok := block.AsAny().(anthropic.TextBlock); ok {
  		fmt.Println(textBlock.Text)
  	}
  }
  ```

  ```java Java
  AnthropicClient client = AnthropicOkHttpClient.builder()
      .authToken(customerAccessToken)
      .build();
  // ...

  var params = MessageCreateParams.builder()
      .model(Model.CLAUDE_OPUS_5_6)
      .maxTokens(1024)
      .addUserMessage("Hello, Claude")
      .build();
  var message = client.messages().create(params);

  for (var block : message.content()) {
      block.text().ifPresent(textBlock -> IO.println(textBlock.text()));
  }
  ```

  ```php PHP
  $client = new Client(authToken: $customerAccessToken);

  $message = $client->messages->create(
      maxTokens: 1024,
      messages: [['role' => 'user', 'content' => 'Hello, Claude']],
      model: Model::CLAUDE_OPUS_5_6,
  );

  foreach ($message->content as $block) {
      if ($block instanceof \Anthropic\Messages\TextBlock) {
          echo $block->text, PHP_EOL;
      }
  }
  ```

  ```ruby Ruby
  client = Anthropic::Client.new(auth_token: customer_access_token)

  message = client.messages.create(
    model: Anthropic::Model::CLAUDE_OPUS_5_6,
    max_tokens: 1024,
    messages: [{ role: "user", content: "Hello, Claude" }]
  )

  message.content.each do |block|
    puts(block.text) if block.is_a?(Anthropic::Models::TextBlock)
  end
  ```

  ```rust Rust
  let client = ClientBuilder::from_env()
      .auth_token(customer_access_token)
      .build()?;

  let question = MessageParam::user("Hello, Claude");
  let params = MessageCreateParams::builder()
      .model(Model::ClaudeOpus5_6)
      .max_tokens(1024)
      .messages([question])
      .build();
  let message = client.messages().create(params).await?;
  println!("{}", message.text());
  ```
</CodeGroup>

A customer’s access token works on these endpoints only:

* `/v1/messages` and `/v1/chat/completions`
* `/v1/messages/count_tokens`
* the Models endpoints

On `/v1/messages` and `/v1/chat/completions`, the access token alone bills the customer. You don’t need the `anthropic-user-profile-id` header or [`billing_policy`](https://platform.claude.com/docs/en/manage-claude/oauth-apps/linked-billing/link-and-bill-a-customer#bill-a-request).

Send every other request and every request that you pay for as your operator service account. That includes requests that use billable code execution, which [can’t bill a customer](https://platform.claude.com/docs/en/manage-claude/oauth-apps/linked-billing#if-you-use-code-execution).

Requests with the token run in the workspace that you set as your app’s default. Archiving it revokes every token in it: see [If you move to another workspace](https://platform.claude.com/docs/en/manage-claude/oauth-apps/linked-billing/set-up-your-app#if-you-move-to-another-workspace). If a request with the token is refused, see [Linked billing errors](https://platform.claude.com/docs/en/manage-claude/oauth-apps/linked-billing/errors).

## Refresh the OAuth tokens

A customer’s access token lasts at most 1 hour. Before it expires, send the customer’s refresh token to the token endpoint for a new pair of tokens. Each refresh token works once, apart from a single repeat within 30 seconds to recover an answer that you lost.

<Warning>
  A refresh token sent again more than 30 seconds after its first use ends the customer’s connection, and you have to link them again.
</Warning>

To make sure that you never send a used token late:

* Turn off automatic retries for the refresh request in your HTTP client and in any proxy.
* Refresh each customer’s OAuth tokens from one service, one refresh at a time for each customer. If the service has replicas, give them a shared lock. Hold it from reading a customer’s stored tokens until the new ones are stored.
* Store the new refresh token before you use the new access token.

The request is a `refresh_token` grant to `auth.claude.com`. It carries the refresh token and your app’s [client authentication](https://platform.claude.com/docs/en/manage-claude/oauth-apps/linked-billing/set-up-your-app#set-up-client-authentication): `client_id` and a client assertion. No SDK covers `auth.claude.com`, so the samples call it over HTTP. They show the plain call with no failure handling:

<CodeGroup exclude="shell:CLI">
  ```bash cURL
  curl https://auth.claude.com/v1/oauth/token \
    -H "content-type: application/json" \
    -d @- <<JSON
  {
    "grant_type": "refresh_token",
    "refresh_token": "$CUSTOMER_REFRESH_TOKEN",
    "client_id": "clid_01ABcDeFgHiJkLmNoPqRsTuV",
    "client_assertion_type": "urn:ietf:params:oauth:client-assertion-type:jwt-bearer",
    "client_assertion": "$CLIENT_ASSERTION"
  }
  JSON
  ```

  <CodeGroupItem language="CLI">
    The `ant` CLI has no command for `auth.claude.com`. Send the refresh with cURL or in your application’s language.
  </CodeGroupItem>

  ```python Python
  import os
  from pathlib import Path

  import httpx2  # comes with the Anthropic SDK


  def refresh_tokens(refresh_token: str) -> dict:
      assertion_file = Path(os.environ["CLIENT_ASSERTION_FILE"])

      response = httpx2.post(
          "https://auth.claude.com/v1/oauth/token",
          json={
              "grant_type": "refresh_token",
              "refresh_token": refresh_token,
              "client_id": "clid_01ABcDeFgHiJkLmNoPqRsTuV",
              "client_assertion_type": "urn:ietf:params:oauth:client-assertion-type:jwt-bearer",
              "client_assertion": assertion_file.read_text().strip(),
          },
          timeout=10,
      )
      if not response.is_success:
          raise RuntimeError(f"Refresh failed: {response.status_code} {response.text}")
      return response.json()  # the new access_token and refresh_token
  ```

  ```typescript TypeScript
  import { readFile } from "node:fs/promises";

  async function refreshTokens(refreshToken: string) {
    const jwt = await readFile(process.env.CLIENT_ASSERTION_FILE!, "utf8");

    const response = await fetch("https://auth.claude.com/v1/oauth/token", {
      method: "POST",
      redirect: "error",
      signal: AbortSignal.timeout(10_000),
      headers: { "content-type": "application/json" },
      body: JSON.stringify({
        grant_type: "refresh_token",
        refresh_token: refreshToken,
        client_id: "clid_01ABcDeFgHiJkLmNoPqRsTuV",
        client_assertion_type: "urn:ietf:params:oauth:client-assertion-type:jwt-bearer",
        client_assertion: jwt.trim()
      })
    });
    if (!response.ok) {
      throw new Error(`Refresh failed: ${response.status} ${await response.text()}`);
    }
    return response.json(); // the new access_token and refresh_token
  }
  ```

  ```csharp C#
  using System.Net.Http.Json;
  using System.Text.Json;

  using var http = new HttpClient { Timeout = TimeSpan.FromSeconds(10) };

  async Task<JsonElement> RefreshTokens(string refreshToken)
  {
      var assertionFile = Environment.GetEnvironmentVariable("CLIENT_ASSERTION_FILE")!;
      var jwt = await File.ReadAllTextAsync(assertionFile);

      using var response = await http.PostAsJsonAsync(
          "https://auth.claude.com/v1/oauth/token",
          new Dictionary<string, string>
          {
              ["grant_type"] = "refresh_token",
              ["refresh_token"] = refreshToken,
              ["client_id"] = "clid_01ABcDeFgHiJkLmNoPqRsTuV",
              ["client_assertion_type"] = "urn:ietf:params:oauth:client-assertion-type:jwt-bearer",
              ["client_assertion"] = jwt.Trim(),
          }
      );
      if (!response.IsSuccessStatusCode)
      {
          var details = await response.Content.ReadAsStringAsync();
          throw new HttpRequestException($"Refresh failed: {(int)response.StatusCode} {details}");
      }

      // The new access_token and refresh_token
      return await response.Content.ReadFromJsonAsync<JsonElement>();
  }
  ```

  ```go Go
  import (
  	"bytes"
  	"encoding/json"
  	"fmt"
  	"io"
  	"net/http"
  	"os"
  	"strings"
  	"time"
  )

  var httpClient = &http.Client{Timeout: 10 * time.Second}

  func refreshTokens(refreshToken string) (map[string]any, error) {
  	jwt, err := os.ReadFile(os.Getenv("CLIENT_ASSERTION_FILE"))
  	if err != nil {
  		return nil, err
  	}

  	body, err := json.Marshal(map[string]string{
  		"grant_type":            "refresh_token",
  		"refresh_token":         refreshToken,
  		"client_id":             "clid_01ABcDeFgHiJkLmNoPqRsTuV",
  		"client_assertion_type": "urn:ietf:params:oauth:client-assertion-type:jwt-bearer",
  		"client_assertion":      strings.TrimSpace(string(jwt)),
  	})
  	if err != nil {
  		return nil, err
  	}

  	endpoint := "https://auth.claude.com/v1/oauth/token"
  	response, err := httpClient.Post(endpoint, "application/json", bytes.NewReader(body))
  	if err != nil {
  		return nil, err
  	}
  	defer response.Body.Close()
  	if response.StatusCode/100 != 2 {
  		details, _ := io.ReadAll(response.Body)
  		return nil, fmt.Errorf("refresh failed: %d %s", response.StatusCode, details)
  	}

  	var tokens map[string]any // the new access_token and refresh_token
  	err = json.NewDecoder(response.Body).Decode(&tokens)
  	return tokens, err
  }
  ```

  ```java Java
  import module java.base;
  import module java.net.http;
  import com.fasterxml.jackson.databind.JsonNode;
  import com.fasterxml.jackson.databind.ObjectMapper; // Jackson comes with the Anthropic SDK

  final HttpClient http = HttpClient.newHttpClient();
  final ObjectMapper mapper = new ObjectMapper();

  JsonNode refreshTokens(String refreshToken) throws Exception {
      var jwt = Files.readString(Path.of(System.getenv("CLIENT_ASSERTION_FILE")));

      var body = mapper.createObjectNode()
          .put("grant_type", "refresh_token")
          .put("refresh_token", refreshToken)
          .put("client_id", "clid_01ABcDeFgHiJkLmNoPqRsTuV")
          .put("client_assertion_type", "urn:ietf:params:oauth:client-assertion-type:jwt-bearer")
          .put("client_assertion", jwt.strip());

      var request = HttpRequest.newBuilder(URI.create("https://auth.claude.com/v1/oauth/token"))
          .header("content-type", "application/json")
          .timeout(Duration.ofSeconds(10))
          .POST(HttpRequest.BodyPublishers.ofString(body.toString()))
          .build();
      var response = http.send(request, HttpResponse.BodyHandlers.ofString());
      if (response.statusCode() / 100 != 2) {
          throw new IOException("Refresh failed: " + response.statusCode() + " " + response.body());
      }
      return mapper.readTree(response.body()); // the new access_token and refresh_token
  }
  ```

  ```php PHP
  function refreshTokens(string $refreshToken): mixed
  {
      $jwt = file_get_contents((string) getenv('CLIENT_ASSERTION_FILE'))
          ?: throw new \RuntimeException('Cannot read the client assertion file');

      $body = json_encode([
          'grant_type' => 'refresh_token',
          'refresh_token' => $refreshToken,
          'client_id' => 'clid_01ABcDeFgHiJkLmNoPqRsTuV',
          'client_assertion_type' => 'urn:ietf:params:oauth:client-assertion-type:jwt-bearer',
          'client_assertion' => trim($jwt),
      ], JSON_THROW_ON_ERROR);

      $context = stream_context_create(['http' => [
          'method' => 'POST',
          'header' => 'content-type: application/json',
          'content' => $body,
          'timeout' => 10,
          'ignore_errors' => true, // keep the body of an error response
      ]]);
      $response = file_get_contents('https://auth.claude.com/v1/oauth/token', context: $context);
      $status = http_get_last_response_headers()[0] ?? '';
      if ($response === false || !preg_match('{^HTTP/\S+ 2}', $status)) {
          throw new \RuntimeException("Refresh failed: {$status} {$response}");
      }

      // The new access_token and refresh_token
      return json_decode($response, associative: true, flags: JSON_THROW_ON_ERROR);
  }
  ```

  ```ruby Ruby
  require "json"
  require "net/http"

  def refresh_tokens(refresh_token)
    jwt = File.read(ENV.fetch("CLIENT_ASSERTION_FILE"))

    body = {
      grant_type: "refresh_token",
      refresh_token:,
      client_id: "clid_01ABcDeFgHiJkLmNoPqRsTuV",
      client_assertion_type: "urn:ietf:params:oauth:client-assertion-type:jwt-bearer",
      client_assertion: jwt.strip
    }
    response = Net::HTTP.start("auth.claude.com", 443, use_ssl: true, read_timeout: 10) do |http|
      http.post("/v1/oauth/token", body.to_json, "content-type" => "application/json")
    end
    unless response.is_a?(Net::HTTPSuccess)
      raise "Refresh failed: #{response.code} #{response.body}"
    end

    JSON.parse(response.body) # the new access_token and refresh_token
  end
  ```

  ```rust Rust
  // cargo add reqwest --features json
  use std::{env, time::Duration};

  use anyhow::{Result, ensure};
  use serde_json::{Value, json};
  use tokio::fs;

  async fn refresh_tokens(refresh_token: &str) -> Result<Value> {
      let assertion = fs::read_to_string(env::var("CLIENT_ASSERTION_FILE")?).await?;

      let request = json!({
          "grant_type": "refresh_token",
          "refresh_token": refresh_token,
          "client_id": "clid_01ABcDeFgHiJkLmNoPqRsTuV",
          "client_assertion_type": "urn:ietf:params:oauth:client-assertion-type:jwt-bearer",
          "client_assertion": assertion.trim(),
      });
      let http = reqwest::Client::builder()
          .redirect(reqwest::redirect::Policy::none())
          .build()?;
      let response = http
          .post("https://auth.claude.com/v1/oauth/token")
          .json(&request)
          .timeout(Duration::from_secs(10))
          .send()
          .await?;
      let status = response.status();
      ensure!(
          status.is_success(),
          "Refresh failed: {status} {}",
          response.text().await?
      );
      Ok(response.json().await?) // the new access_token and refresh_token
  }
  ```
</CodeGroup>

The response holds a new access token and a new refresh token. `expires_in` and `refresh_token_expires_in` give their lifetimes in seconds. The new refresh token replaces the one you sent, and the earlier access token stops working within a few minutes.

Before you send a token again after a failed refresh, read [what to do if a refresh fails](https://platform.claude.com/docs/en/manage-claude/oauth-apps/linked-billing/credential-for-each-customer#if-a-refresh-fails). Some retries end the connection, and some failures mean that you pause every customer’s refreshes. The [full refresh sample](https://platform.claude.com/docs/en/manage-claude/oauth-apps/linked-billing/credential-for-each-customer#full-refresh-sample) handles those failures.

A refresh token lasts at most 1 year from the code exchange, and a refresh doesn’t extend that. Before it expires, [link the customer again](https://platform.claude.com/docs/en/manage-claude/oauth-apps/linked-billing/manage-customers#link-a-customer-again).

## Run an agent in a sandbox

Before you use this section, read section 4.1(b) of the [Linked Billing Beta Terms](https://www.anthropic.com/legal/linked-billing-terms). If you have a question about it, ask your Anthropic account team.

When an agent works for one customer in a sandbox, follow these rules:

* Give the sandbox only the access token, never the refresh token. Your back end refreshes the tokens and sends each new access token to the sandbox.
* Decide which customer a sandbox serves from the sandbox’s own identity, such as its pod identity. Never decide from a value that the sandbox sends.
* Send a sandbox only the token of the customer it serves.
* Give the sandbox no mounted identity token and no access to a cloud metadata server.

That last rule keeps the sandbox from getting a JWT that matches your app’s client authentication or one of your [federation rules](https://platform.claude.com/docs/en/manage-claude/workload-identity-federation). With such a JWT, code in the sandbox could authenticate as your app or as one of your service accounts.

The Anthropic SDK, Claude Code, and the [Claude Agent SDK](https://code.claude.com/docs/en/agent-sdk/overview) can read the access token from a credentials file in a configuration profile. For the file’s format, see [Profile configuration file](https://platform.claude.com/docs/en/manage-claude/wif-reference#profile-configuration-file). To set up the sandbox:

<Steps>
  <Step title="Add a profile">
    In the sandbox, create a configuration directory. Inside it, add a profile at `configs/customer.json` whose authentication type is `user_oauth`. Don’t give the profile a `client_id`: with one, the SDK expects a refresh token in the file and refreshes the token itself.

    <File filename="configs/customer.json">
      ```json
      {
        "version": "1.0",
        "authentication": {
          "type": "user_oauth"
        }
      }
      ```
    </File>
  </Step>

  <Step title="Write the access token">
    Before the agent starts, write the access token to `credentials/customer.json` in the same configuration directory, so that `configs` and `credentials` sit side by side. Write it again right after each refresh. `expires_at` is the token’s expiry time in Unix seconds. For code that writes it safely, see [When you write each new access token to a sandbox](https://platform.claude.com/docs/en/manage-claude/oauth-apps/linked-billing/credential-for-each-customer#when-you-write-each-new-token-to-a-sandbox).

    ```json credentials/customer.json
    {
      "type": "oauth_token",
      "access_token": "sk-ant-oat01-...",
      "expires_at": 1793635200
    }
    ```
  </Step>

  <Step title="Point the client at the profile">
    Set `ANTHROPIC_CONFIG_DIR` to the configuration directory and `ANTHROPIC_PROFILE` to `customer`.
  </Step>

  <Step title="Remove every other credential">
    Unset every other credential in the sandbox, because each can take precedence over the profile. These include:

    * the `ANTHROPIC_API_KEY` and `ANTHROPIC_AUTH_TOKEN` environment variables
    * Claude Code’s `CLAUDE_CODE_OAUTH_TOKEN` environment variable and `apiKeyHelper` setting
  </Step>
</Steps>

The SDK picks up each new token without a restart: see [When you write each new access token to a sandbox](https://platform.claude.com/docs/en/manage-claude/oauth-apps/linked-billing/credential-for-each-customer#when-you-write-each-new-token-to-a-sandbox).

## Check the result

To confirm that a request billed the customer, see [where a billed request appears](https://platform.claude.com/docs/en/manage-claude/oauth-apps/linked-billing/link-and-bill-a-customer#check-the-result). To confirm that a token is limited to its customer:

* A request with the token that names another of your user profiles gets `400 invalid_request_error`.
* A few minutes after a refresh, a request with the earlier access token gets `401 authentication_error`.

## Decide whether to turn off operator-only authentication

By default, your operator service account can bill any linked customer without the customer’s access token. It names the customer’s user profile and sets `bill_to: "user_profile"` in [`billing_policy`](https://platform.claude.com/docs/en/manage-claude/oauth-apps/linked-billing/link-and-bill-a-customer#bill-a-request). This default is called operator-only authentication, and it keeps working after a customer’s access token expires.

Once every customer’s requests use their own access token, you can turn off operator-only authentication. Then, only a customer’s own access token can bill them, so a bug that names the wrong user profile can’t bill the wrong customer.

Every customer’s requests then depend on refreshes. If you lose a customer’s refresh token, you can’t bill them until they [link again](https://platform.claude.com/docs/en/manage-claude/oauth-apps/linked-billing/manage-customers#link-a-customer-again). Anything that stops refreshes, such as turning off **Offline access** or clearing the [default workspace](https://platform.claude.com/docs/en/manage-claude/oauth-apps/linked-billing/set-up-your-app#default-workspace), makes every customer’s requests fail as their access tokens expire.

The Claude Console checks only that your app has `billing:attribution`, `offline_access`, and a default workspace. Before you turn off operator-only authentication, check these yourself:

* Your store holds a refresh token for every linked customer.
* Your requests with their access tokens work.

To turn off operator-only authentication:

1. Open the app’s **Client authentication** tab in the Console.
2. Under the operator service account, turn on **Disable operator-only tokenless authentication** and confirm in the dialog box. Its name in the API is `disable_operator_only_auth`.

These rules then apply:

* A request from the service account alone that sets `bill_to: "user_profile"` for a linked customer gets `403 user_profile_not_billable`. The customer still shows as **Linked**, so watch your logs for this error.
* The service account can still manage user profiles and send the requests that you pay for.
* To go back to the default, turn the same setting off.

## Technical details, rules, and special cases

The rest of this page is the detail behind the steps. It covers failed refreshes, a full refresh sample, and how an API key or a refresh affects a running client. A customer who approved only the deprecated scope has no access token of their own: see [If you still use the deprecated scope](https://platform.claude.com/docs/en/manage-claude/oauth-apps/linked-billing/set-up-your-app#if-you-still-use-the-deprecated-scope).

### If a refresh fails

A refresh replaces the refresh token that you sent. What happens when the replaced token arrives again depends on when it arrives:

* **Within 30 seconds, the first time:** It returns a new pair of tokens and revokes the pair that you never received. This lets you repeat a refresh whose answer you lost.
* **Within 30 seconds, the first time, if the token that you sent was under 30 seconds old when it was replaced:** It gets `invalid_grant`, and the connection stays.
* **Within 30 seconds, any later time:** It gets `invalid_grant`, and the connection stays.
* **After 30 seconds:** It gets `invalid_grant` and ends the connection. Every token is revoked, the customer shows as **Unlinked**, and nothing can bill them until they link again.

After a failed refresh, what to do depends on whether the refresh token reached `auth.claude.com` and was used:

| What the refresh got | What it means | What to do |
| ----- | ----- | ----- |
| The request couldn’t reach `auth.claude.com`, including a connect timeout | The token wasn’t sent | Send it again later |
| `429` | Nothing was revoked | Wait, then send it again |
| A `503` refusal: a `retry-after` header and `"type": "error"` at the top level of the body | Nothing was revoked | Wait, then send it again |
| Any other `4xx`, except `invalid_grant` | Nothing was revoked | Fix the cause, then send it again |
| Any other `5xx` or a network drop after the request went out | It might have worked | Send it once more, right away |
| No answer in time (a read timeout) | It might still be running | Don’t send it again |
| `invalid_grant` | The token can’t be used now | Stop sending it |

**Wait, then send it again:** Wait at least as long as `retry-after` says. If a `429` has no `retry-after` header, back off before you send it again. A `503` that lacks either mark counts as any other `5xx`.

**Fix the cause, then send it again:**

* `unauthorized_client`: `error_description` usually names the cause, such as a missing default workspace or `offline_access` no longer on your app.
* `invalid_client`: your client assertion failed. Check it against [Client assertion claims](https://platform.claude.com/docs/en/manage-claude/oauth-apps/endpoints-and-parameters#client-assertion-claims).
* `invalid_scope`: the request sent a `scope` parameter, or `billing:attribution` is no longer on your app.
* Any other `4xx`, such as `invalid_request`: correct the request.

If you changed or archived the operator service account, every refresh of a working token gets `unauthorized_client`, and sending again can’t help. See [If you change the service account](https://platform.claude.com/docs/en/manage-claude/oauth-apps/linked-billing/set-up-your-app#if-you-change-the-service-account).

**Send it once more, right away:** `auth.claude.com` must receive the second request within 30 seconds of replacing the token. You can’t see when that was, so count from when you sent the first request, and leave time for the second to arrive. Then:

* If the second request returns new tokens, store them and use only them.
* If it returns anything else, gets no answer, or can’t go out in time, don’t send the token again.

**Don’t send it again:** After a read timeout or a lost answer that you can’t recover, stop refreshing that customer and [link them again](https://platform.claude.com/docs/en/manage-claude/oauth-apps/linked-billing/manage-customers#link-a-customer-again).

**Stop sending it:** Stop refreshing that customer. `invalid_grant` usually means one of these, and the response doesn’t say which, so check the first two before you link anyone again:

* The customer’s organization is suspended. Don’t unlink the customer, and keep the refresh token: it works again after the suspension ends. To find out, ask [Anthropic support](https://support.claude.com/en/articles/9015913-how-to-get-support) or your Anthropic account team if you have one.
* Every customer’s refresh got `invalid_grant` at the same time. Look for a cause on your side, such as an [archived workspace](https://platform.claude.com/docs/en/manage-claude/oauth-apps/linked-billing/set-up-your-app#if-you-move-to-another-workspace).
* The token expired or was already used, the connection ended, or its workspace was archived. [Link the customer again](https://platform.claude.com/docs/en/manage-claude/oauth-apps/linked-billing/manage-customers#link-a-customer-again).

A lost network connection, a `5xx` response, or a timeout can mean that `auth.claude.com` has a fault. If one made you stop refreshing a customer, keep the fault from costing you more connections:

1. Pause the refreshes of your other customers.
2. Refresh one customer.
3. Resume the rest only after that refresh returns new tokens. If it gets `invalid_grant`, try another customer. After anything else, keep the rest paused and follow the table.

### Full refresh sample

This version of the refresh follows [If a refresh fails](https://platform.claude.com/docs/en/manage-claude/oauth-apps/linked-billing/credential-for-each-customer#if-a-refresh-fails). It adds these safeguards to the plain call:

* It refreshes when the access token has less than 10 minutes left.
* It holds a lock for each customer from reading the stored tokens until the new ones are stored.
* Before the refresh token leaves the process, it marks the stored tokens `on_hold` (typescript, java, php: `onHold`; csharp, go: `OnHold`), so that a crash can’t lead to a second send.
* It waits up to 2 seconds to reach `auth.claude.com` and 10 seconds for an answer.
* It sends a second request only within 4 seconds of the first. That leaves time for the second to arrive within the 30 seconds. It also keeps the second inside the 10-second wait, so that a request that timed out is never sent again.
* If only the write to your secret store fails, it tries the write again and doesn’t refresh again.

The sample leaves three things to you:

* a lock that all your replicas share, because its own lock doesn’t reach your other replicas
* waiting and sending again after a `429` or a `503` refusal, which it reports as an error
* pausing the refreshes of your other customers after a lost refresh, on every replica

Call the refresh function for each customer more often than every 10 minutes, so that it always runs inside that margin.

`refresh_connection()` (typescript, go, java, php: `refreshConnection()`; csharp: `Connections.RefreshConnection()`) fails with `RefreshOnHoldError` (csharp, java, php: `RefreshOnHoldException`) when a refresh token must not be sent again. It also fails on every later call for that customer. The stored record keeps `on_hold` (typescript, java, php: `onHold`; csharp, go: `OnHold`) and `hold_reason` (typescript, java, php: `holdReason`; csharp, go: `HoldReason`), so that you can tell later why the hold was set. When only the write failed, the error’s `new_tokens` (typescript, java, php: `newTokens`; csharp, go: `NewTokens`) holds the tokens to store.

The following setup defines the shared names. You write `load_tokens()` (typescript, go, java, php: `loadTokens()`; csharp: `LoadTokens()`) and `save_tokens()` (typescript, go, java, php: `saveTokens()`; csharp: `SaveTokens()`) for your own secret store.

<CodeGroup exclude="shell:cURL, shell:CLI">
  <CodeGroupItem language="cURL">
    This setup goes with the refresh function that follows, which needs more logic than a single shell command. Write both in your application’s language.
  </CodeGroupItem>

  <CodeGroupItem language="CLI">
    This setup goes with the refresh function that follows, which needs more logic than a single shell command. Write both in your application’s language.
  </CodeGroupItem>

  ```python Python
  import os
  import threading
  import time
  from collections import defaultdict
  from dataclasses import dataclass, field, replace
  from pathlib import Path

  import httpx2  # comes with the Anthropic SDK

  TOKEN_URL = "https://auth.claude.com/v1/oauth/token"
  CLIENT_ID = "clid_01ABcDeFgHiJkLmNoPqRsTuV"
  JWT_BEARER = "urn:ietf:params:oauth:client-assertion-type:jwt-bearer"
  REFRESH_MARGIN_SECONDS = 600
  REQUEST_TIMEOUT = httpx2.Timeout(10, connect=2)
  SECOND_REQUEST_DEADLINE_SECONDS = 4  # keep this under the 10-second read timeout


  @dataclass
  class ConnectionTokens:
      refresh_token: str = field(repr=False)
      access_token: str = field(repr=False)
      expires_at: int  # Unix seconds
      refresh_expires_at: int  # Unix seconds
      on_hold: bool = False  # True: the refresh token might have been used
      hold_reason: str | None = None  # "lost" or "invalid_grant"


  class RefreshOnHoldError(Exception):
      """The refresh token must not be sent again. Don't catch this to try again.

      If new_tokens is set, only the write failed: store those tokens.
      """

      new_tokens: ConnectionTokens | None = None


  def client_assertion() -> str:
      """Reads the JWT that authenticates your app to auth.claude.com."""
      return Path(os.environ["CLIENT_ASSERTION_FILE"]).read_text().strip()


  def load_tokens(connection_id: str) -> ConnectionTokens:
      """Reads the connection's newest tokens from your secret store."""
      raise NotImplementedError("Read the tokens from your secret store.")


  def save_tokens(connection_id: str, tokens: ConnectionTokens) -> None:
      """Writes the connection's newest tokens to your secret store."""
      raise NotImplementedError("Write the tokens to your secret store.")
  ```

  ```typescript TypeScript
  import { readFile } from "node:fs/promises";
  import type { IncomingHttpHeaders } from "node:http";
  import { request } from "node:https";

  const TOKEN_URL = "https://auth.claude.com/v1/oauth/token";
  const CLIENT_ID = "clid_01ABcDeFgHiJkLmNoPqRsTuV";
  const JWT_BEARER = "urn:ietf:params:oauth:client-assertion-type:jwt-bearer";
  const REFRESH_MARGIN_SECONDS = 600;
  const SECOND_REQUEST_DEADLINE_MS = 4_000; // keep this under the 10-second timeout

  interface ConnectionTokens {
    refreshToken: string;
    accessToken: string;
    expiresAt: number; // Unix seconds
    refreshExpiresAt: number; // Unix seconds
    onHold?: boolean; // true: the refresh token might have been used
    holdReason?: "lost" | "invalid_grant";
  }

  /** The refresh token must not be sent again. Don't catch this to try again. */
  class RefreshOnHoldError extends Error {
    override name = "RefreshOnHoldError";
    readonly #newTokens?: ConnectionTokens; // private, so that printing the error doesn't show them

    constructor(message: string, newTokens?: ConnectionTokens) {
      super(message);
      this.#newTokens = newTokens;
    }

    /** If set, only the write failed: store these tokens. */
    get newTokens() {
      return this.#newTokens;
    }
  }

  /** Reads the JWT that authenticates your app to auth.claude.com. */
  async function clientAssertion(): Promise<string> {
    return (await readFile(process.env.CLIENT_ASSERTION_FILE!, "utf8")).trim();
  }

  /** Reads the connection's newest tokens from your secret store. */
  async function loadTokens(connectionId: string): Promise<ConnectionTokens> {
    throw new Error("Read the tokens from your secret store.");
  }

  /** Writes the connection's newest tokens to your secret store. */
  async function saveTokens(connectionId: string, tokens: ConnectionTokens): Promise<void> {
    throw new Error("Write the tokens to your secret store.");
  }
  ```

  ```csharp C#
  using System.Collections.Concurrent;
  using System.Diagnostics;
  using System.Text;
  using System.Text.Json;

  record ConnectionTokens(
      string RefreshToken,
      string AccessToken,
      long ExpiresAt, // Unix seconds
      long RefreshExpiresAt, // Unix seconds
      bool OnHold = false, // true: the refresh token might have been used
      string? HoldReason = null // "lost" or "invalid_grant"
  )
  {
      // Keeps the tokens out of logs.
      public override string ToString() =>
          $"ConnectionTokens {{ ExpiresAt = {ExpiresAt}, OnHold = {OnHold}, HoldReason = {HoldReason} }}";
  }

  /// <summary>The refresh token must not be sent again. Don't catch this to try again.</summary>
  class RefreshOnHoldException(string message) : Exception(message)
  {
      /// <summary>If set, only the write failed: store these tokens.</summary>
      public ConnectionTokens? NewTokens { get; init; }
  }

  static partial class Connections
  {
      const string TokenUrl = "https://auth.claude.com/v1/oauth/token";
      const string ClientId = "clid_01ABcDeFgHiJkLmNoPqRsTuV";
      const string JwtBearer = "urn:ietf:params:oauth:client-assertion-type:jwt-bearer";
      const int RefreshMarginSeconds = 600;
      static readonly TimeSpan SecondRequestDeadline = TimeSpan.FromSeconds(4); // keep this under the 10-second timeout

      /// <summary>Reads the JWT that authenticates your app to auth.claude.com.</summary>
      static string ClientAssertion() =>
          File.ReadAllText(Environment.GetEnvironmentVariable("CLIENT_ASSERTION_FILE")!).Trim();

      /// <summary>Reads the connection's newest tokens from your secret store.</summary>
      static Task<ConnectionTokens> LoadTokens(string connectionId) =>
          throw new NotImplementedException("Read the tokens from your secret store.");

      /// <summary>Writes the connection's newest tokens to your secret store.</summary>
      static Task SaveTokens(string connectionId, ConnectionTokens tokens) =>
          throw new NotImplementedException("Write the tokens to your secret store.");
  }
  ```

  ```go Go
  import (
  	"bytes"
  	"encoding/json"
  	"errors"
  	"fmt"
  	"io"
  	"net"
  	"net/http"
  	"net/http/httptrace"
  	"os"
  	"strings"
  	"sync"
  	"time"
  )

  const (
  	tokenURL              = "https://auth.claude.com/v1/oauth/token"
  	clientID              = "clid_01ABcDeFgHiJkLmNoPqRsTuV"
  	jwtBearer             = "urn:ietf:params:oauth:client-assertion-type:jwt-bearer"
  	refreshMargin         = 10 * time.Minute
  	secondRequestDeadline = 4 * time.Second // keep this under the 10-second timeout
  )

  var httpClient = &http.Client{
  	Timeout: 10 * time.Second,
  	Transport: &http.Transport{
  		Proxy:               http.ProxyFromEnvironment,
  		DialContext:         (&net.Dialer{Timeout: 2 * time.Second}).DialContext,
  		TLSHandshakeTimeout: 2 * time.Second,
  	},
  	CheckRedirect: func(*http.Request, []*http.Request) error { return http.ErrUseLastResponse },
  }

  type ConnectionTokens struct {
  	RefreshToken     string
  	AccessToken      string
  	ExpiresAt        int64  // Unix seconds
  	RefreshExpiresAt int64  // Unix seconds
  	OnHold           bool   // true: the refresh token might have been used
  	HoldReason       string // "lost" or "invalid_grant"
  }

  // String keeps the tokens out of logs.
  func (t ConnectionTokens) String() string {
  	return fmt.Sprintf("ConnectionTokens{ExpiresAt: %d, OnHold: %t, HoldReason: %q}", t.ExpiresAt, t.OnHold, t.HoldReason)
  }

  // RefreshOnHoldError means the refresh token must not be sent again. Don't try again.
  type RefreshOnHoldError struct {
  	Message   string
  	NewTokens *ConnectionTokens // if set, only the write failed: store these tokens
  }

  func (e *RefreshOnHoldError) Error() string { return e.Message }

  // clientAssertion reads the JWT that authenticates your app to auth.claude.com.
  func clientAssertion() (string, error) {
  	jwt, err := os.ReadFile(os.Getenv("CLIENT_ASSERTION_FILE"))
  	return strings.TrimSpace(string(jwt)), err
  }

  // loadTokens reads the connection's newest tokens from your secret store.
  func loadTokens(connectionID string) (ConnectionTokens, error) {
  	return ConnectionTokens{}, errors.New("read the tokens from your secret store")
  }

  // saveTokens writes the connection's newest tokens to your secret store.
  func saveTokens(connectionID string, tokens ConnectionTokens) error {
  	return errors.New("write the tokens to your secret store")
  }
  ```

  ```java Java
  import module java.base;
  import module java.net.http;
  import com.fasterxml.jackson.databind.JsonNode;
  import com.fasterxml.jackson.databind.ObjectMapper; // Jackson comes with the Anthropic SDK

  static final URI TOKEN_URL = URI.create("https://auth.claude.com/v1/oauth/token");
  static final String CLIENT_ID = "clid_01ABcDeFgHiJkLmNoPqRsTuV";
  static final String JWT_BEARER = "urn:ietf:params:oauth:client-assertion-type:jwt-bearer";
  static final long REFRESH_MARGIN_SECONDS = 600;
  static final Duration SECOND_REQUEST_DEADLINE = Duration.ofSeconds(4); // keep this under the 10-second read timeout

  record ConnectionTokens(
      String refreshToken,
      String accessToken,
      long expiresAt, // Unix seconds
      long refreshExpiresAt, // Unix seconds
      boolean onHold, // true: the refresh token might have been used
      String holdReason // "lost" or "invalid_grant"
  ) {
      @Override // keeps the tokens out of logs
      public String toString() {
          return "ConnectionTokens[expiresAt=" + expiresAt + ", onHold=" + onHold + ", holdReason=" + holdReason + "]";
      }

      ConnectionTokens withHold(String reason) {
          return new ConnectionTokens(refreshToken, accessToken, expiresAt, refreshExpiresAt, true, reason);
      }
  }

  record AccessToken(String value, long expiresAt /* Unix seconds */) {
      @Override // keeps the token out of logs
      public String toString() {
          return "AccessToken[expiresAt=" + expiresAt + "]";
      }
  }

  /** The refresh token must not be sent again. Don't catch this to try again. */
  static class RefreshOnHoldException extends RuntimeException {
      /** If set, only the write failed: store these tokens. */
      ConnectionTokens newTokens;

      RefreshOnHoldException(String message) {
          super(message);
      }
  }

  /** Reads the JWT that authenticates your app to auth.claude.com. */
  String clientAssertion() throws IOException {
      return Files.readString(Path.of(System.getenv("CLIENT_ASSERTION_FILE"))).strip();
  }

  /** Reads the connection's newest tokens from your secret store. */
  ConnectionTokens loadTokens(String connectionId) throws IOException {
      throw new UnsupportedOperationException("Read the tokens from your secret store.");
  }

  /** Writes the connection's newest tokens to your secret store. */
  void saveTokens(String connectionId, ConnectionTokens tokens) throws IOException {
      throw new UnsupportedOperationException("Write the tokens to your secret store.");
  }
  ```

  ```php PHP
  const TOKEN_URL = 'https://auth.claude.com/v1/oauth/token';
  const CLIENT_ID = 'clid_01ABcDeFgHiJkLmNoPqRsTuV';
  const JWT_BEARER = 'urn:ietf:params:oauth:client-assertion-type:jwt-bearer';
  const REFRESH_MARGIN_SECONDS = 600;
  const SECOND_REQUEST_DEADLINE_SECONDS = 4; // keep this under the 10-second timeout

  final class ConnectionTokens
  {
      public function __construct(
          public readonly string $refreshToken,
          public readonly string $accessToken,
          public readonly int $expiresAt, // Unix seconds
          public readonly int $refreshExpiresAt, // Unix seconds
          public readonly bool $onHold = false, // true: the refresh token might have been used
          public readonly ?string $holdReason = null, // 'lost' or 'invalid_grant'
      ) {}

      /** Keeps the tokens out of var_dump and print_r. */
      public function __debugInfo(): array
      {
          return ['expiresAt' => $this->expiresAt, 'onHold' => $this->onHold, 'holdReason' => $this->holdReason];
      }

      public function withHold(string $reason): self
      {
          return new self(
              refreshToken: $this->refreshToken,
              accessToken: $this->accessToken,
              expiresAt: $this->expiresAt,
              refreshExpiresAt: $this->refreshExpiresAt,
              onHold: true,
              holdReason: $reason,
          );
      }
  }

  /** The refresh token must not be sent again. Don't catch this to try again. */
  final class RefreshOnHoldException extends \RuntimeException
  {
      /** If set, only the write failed: store these tokens. */
      public ?ConnectionTokens $newTokens = null;
  }

  /** Reads the JWT that authenticates your app to auth.claude.com. */
  function clientAssertion(): string
  {
      $jwt = file_get_contents((string) getenv('CLIENT_ASSERTION_FILE'))
          ?: throw new \RuntimeException('Cannot read the client assertion file');
      return trim($jwt);
  }

  /** Reads the connection's newest tokens from your secret store. */
  function loadTokens(string $connectionId): ConnectionTokens
  {
      throw new \LogicException('Read the tokens from your secret store.');
  }

  /** Writes the connection's newest tokens to your secret store. */
  function saveTokens(string $connectionId, ConnectionTokens $tokens): void
  {
      throw new \LogicException('Write the tokens to your secret store.');
  }
  ```

  ```ruby Ruby
  require "json"
  require "net/http"

  TOKEN_URL = URI("https://auth.claude.com/v1/oauth/token")
  CLIENT_ID = "clid_01ABcDeFgHiJkLmNoPqRsTuV"
  JWT_BEARER = "urn:ietf:params:oauth:client-assertion-type:jwt-bearer"
  REFRESH_MARGIN_SECONDS = 600
  SECOND_REQUEST_DEADLINE_SECONDS = 4 # keep this under the 10-second read timeout

  ConnectionTokens = Data.define(
    :refresh_token,
    :access_token,
    :expires_at, # Unix seconds
    :refresh_expires_at, # Unix seconds
    :on_hold, # true: the refresh token might have been used
    :hold_reason # "lost" or "invalid_grant"
  ) do
    def initialize(on_hold: false, hold_reason: nil, **) = super

    # Keeps the tokens out of logs.
    def inspect = "#<data ConnectionTokens expires_at=#{expires_at} on_hold=#{on_hold} hold_reason=#{hold_reason.inspect}>"
    alias_method :to_s, :inspect
  end

  # The refresh token must not be sent again. Don't rescue this to try again.
  # If new_tokens is set, only the write failed: store those tokens.
  class RefreshOnHoldError < StandardError
    attr_accessor :new_tokens
  end

  # Reads the JWT that authenticates your app to auth.claude.com.
  def client_assertion = File.read(ENV.fetch("CLIENT_ASSERTION_FILE")).strip

  # Reads the connection's newest tokens from your secret store.
  def load_tokens(connection_id)
    raise NotImplementedError, "Read the tokens from your secret store."
  end

  # Writes the connection's newest tokens to your secret store.
  def save_tokens(connection_id, tokens)
    raise NotImplementedError, "Write the tokens to your secret store."
  end
  ```

  ```rust Rust
  // cargo add reqwest --features json
  use std::{
      collections::HashMap,
      env, fmt,
      sync::{Arc, LazyLock},
      time::{Duration, Instant, UNIX_EPOCH},
  };

  use anyhow::{Result, bail, ensure};
  use reqwest::{StatusCode, redirect, retry};
  use serde_json::{Value, json};
  use tokio::{fs, sync::Mutex, time::sleep};

  const TOKEN_URL: &str = "https://auth.claude.com/v1/oauth/token";
  const CLIENT_ID: &str = "clid_01ABcDeFgHiJkLmNoPqRsTuV";
  const JWT_BEARER: &str = "urn:ietf:params:oauth:client-assertion-type:jwt-bearer";
  const REFRESH_MARGIN_SECONDS: u64 = 600;
  const CONNECT_TIMEOUT: Duration = Duration::from_secs(2);
  const REQUEST_TIMEOUT: Duration = Duration::from_secs(10);
  // Keep this under the 10-second request timeout.
  const SECOND_REQUEST_DEADLINE: Duration = Duration::from_secs(4);

  #[derive(Clone, Copy, Debug)]
  enum HoldReason {
      Lost,
      InvalidGrant,
  }

  #[derive(Clone)]
  struct ConnectionTokens {
      refresh_token: String,
      access_token: String,
      expires_at: u64,         // Unix seconds
      refresh_expires_at: u64, // Unix seconds
      on_hold: bool,           // true: the refresh token might have been used
      hold_reason: Option<HoldReason>,
  }

  // Keeps the tokens out of logs.
  impl fmt::Debug for ConnectionTokens {
      fn fmt(&self, formatter: &mut fmt::Formatter<'_>) -> fmt::Result {
          formatter.write_str("ConnectionTokens { .. }")
      }
  }

  /// The refresh token must not be sent again. Don't handle this by trying again.
  ///
  /// If `new_tokens` is set, only the write failed: store those tokens.
  #[derive(Debug, thiserror::Error)]
  #[error(
      "Connection {connection_id} is on hold. {reason} Don't send its refresh token again: that \
       can end the customer's link. See \"If a refresh fails\" in the Linked billing docs."
  )]
  struct RefreshOnHoldError {
      connection_id: String,
      reason: String,
      new_tokens: Option<ConnectionTokens>,
  }

  /// Reads the JWT that authenticates your app to auth.claude.com.
  async fn client_assertion() -> Result<String> {
      let assertion = fs::read_to_string(env::var("CLIENT_ASSERTION_FILE")?).await?;
      Ok(assertion.trim().to_owned())
  }

  /// Reads the connection's newest tokens from your secret store.
  async fn load_tokens(connection_id: &str) -> Result<ConnectionTokens> {
      unimplemented!("Read the tokens from your secret store.")
  }

  /// Writes the connection's newest tokens to your secret store.
  async fn save_tokens(connection_id: &str, tokens: &ConnectionTokens) -> Result<()> {
      unimplemented!("Write the tokens to your secret store.")
  }
  ```
</CodeGroup>

The following refresh function uses that setup:

<CodeGroup exclude="shell:cURL, shell:CLI">
  <CodeGroupItem language="cURL">
    This refresh needs more logic than a single shell command. Write it in your application’s language.
  </CodeGroupItem>

  <CodeGroupItem language="CLI">
    This refresh needs more logic than a single shell command. Write it in your application’s language.
  </CodeGroupItem>

  ```python Python
  connection_locks: defaultdict[str, threading.Lock] = defaultdict(threading.Lock)


  def error_body(response: httpx2.Response) -> dict:
      try:
          body = response.json()
      except ValueError:
          return {}
      return body if isinstance(body, dict) else {}


  def is_lost(response: httpx2.Response) -> bool:
      """True for a 5xx response that can follow a refresh that took effect."""
      if response.status_code < 500:
          return False
      refused = (
          response.status_code == 503
          and error_body(response).get("type") == "error"
          and "retry-after" in response.headers
      )
      return not refused


  def hold_error(connection_id: str, reason: str) -> RefreshOnHoldError:
      return RefreshOnHoldError(
          f"Connection {connection_id} is on hold. {reason} Don't send its refresh token"
          " again: that can end the customer's link. See"
          ' "If a refresh fails" in the Linked billing docs.'
      )


  def refresh_connection(connection_id: str, *, force: bool = False) -> tuple[str, int]:
      """Returns a current access token and its expiry time in Unix seconds.

      Call this from your schedule. Pass force=True to refresh a token that isn't
      close to its expiry. Raises RefreshOnHoldError when the refresh token must not be
      sent again, and httpx2.HTTPStatusError for a refusal that keeps it.
      """
      # This lock works inside one process only.
      with connection_locks[connection_id]:
          tokens = load_tokens(connection_id)
          if tokens.on_hold:
              raise hold_error(connection_id, f"Reason: {tokens.hold_reason}.")
          if not force and tokens.expires_at - time.time() > REFRESH_MARGIN_SECONDS:
              return tokens.access_token, tokens.expires_at
          request = {
              "grant_type": "refresh_token",
              "refresh_token": tokens.refresh_token,
              "client_id": CLIENT_ID,
              "client_assertion_type": JWT_BEARER,
              "client_assertion": client_assertion(),
          }
          # Hold first, so that the hold stays if the process stops mid-refresh.
          held = replace(tokens, on_hold=True, hold_reason="lost")
          save_tokens(connection_id, held)
          issued_at = int(time.time())
          started = time.monotonic()
          # Don't add retries: a late retry ends the customer's link.
          try:
              response = httpx2.post(TOKEN_URL, json=request, timeout=REQUEST_TIMEOUT)
              lost = is_lost(response)
          except (httpx2.ConnectError, httpx2.ConnectTimeout):
              # The refresh token never left this process, so take the hold off.
              save_tokens(connection_id, tokens)
              raise
          except httpx2.TransportError:
              lost = True
          if lost:
              if time.monotonic() - started > SECOND_REQUEST_DEADLINE_SECONDS:
                  raise hold_error(connection_id, "A refresh got no usable answer.")
              try:
                  response = httpx2.post(TOKEN_URL, json=request, timeout=REQUEST_TIMEOUT)
              except httpx2.TransportError:
                  raise hold_error(
                      connection_id, "Two refreshes got no answer."
                  ) from None
              if response.status_code != 200:
                  raise hold_error(connection_id, "The second refresh failed.")
          if error_body(response).get("error") == "invalid_grant":
              save_tokens(connection_id, replace(held, hold_reason="invalid_grant"))
              raise hold_error(connection_id, "The refresh returned invalid_grant.")
          if response.status_code != 200:
              # A refusal that keeps the refresh token, so take the hold off.
              save_tokens(connection_id, tokens)
              response.raise_for_status()
          body = response.json()
          tokens = ConnectionTokens(
              refresh_token=body["refresh_token"],
              access_token=body["access_token"],
              expires_at=issued_at + body["expires_in"],
              refresh_expires_at=issued_at + body["refresh_token_expires_in"],
          )
          # Retry only the write. Don't refresh again.
          for attempt in range(5):
              try:
                  save_tokens(connection_id, tokens)
                  return tokens.access_token, tokens.expires_at
              except OSError:  # your secret store's error type
                  if attempt < 4:
                      time.sleep(2**attempt)
          error = hold_error(
              connection_id,
              "The refresh succeeded, but the new tokens could not be saved.",
          )
          error.new_tokens = tokens
          raise error
  ```

  ```typescript TypeScript
  const connectionLocks = new Map<string, Promise<unknown>>();

  function withConnectionLock<T>(connectionId: string, work: () => Promise<T>): Promise<T> {
    const result = (connectionLocks.get(connectionId) ?? Promise.resolve()).then(work, work);
    connectionLocks.set(
      connectionId,
      result.catch(() => {})
    );
    return result;
  }

  class NotSent extends Error {}

  interface TokenResponse {
    status: number;
    headers: IncomingHttpHeaders;
    text: string;
  }

  function post(body: string): Promise<TokenResponse> {
    return new Promise((resolve, reject) => {
      let connected = false;
      const req = request(
        TOKEN_URL,
        {
          method: "POST",
          agent: false, // a new connection for each request
          headers: { "content-type": "application/json" },
          signal: AbortSignal.timeout(10_000)
        },
        (response) => {
          let text = "";
          response.setEncoding("utf8");
          response.on("data", (chunk: string) => (text += chunk));
          response.on("end", () =>
            resolve({ status: response.statusCode!, headers: response.headers, text })
          );
          response.on("error", reject);
        }
      );
      const connectTimer = setTimeout(
        () => req.destroy(new Error("No connection in 2 seconds")),
        2_000
      );
      req.on("socket", (socket) =>
        socket.once("secureConnect", () => {
          connected = true;
          clearTimeout(connectTimer);
        })
      );
      req.on("error", (error) => {
        clearTimeout(connectTimer);
        reject(connected ? error : new NotSent(error.message, { cause: error }));
      });
      req.end(body);
    });
  }

  function errorBody(response: TokenResponse): Record<string, unknown> {
    try {
      const body: unknown = JSON.parse(response.text);
      return typeof body === "object" && body !== null ? (body as Record<string, unknown>) : {};
    } catch {
      return {};
    }
  }

  /** True for a 5xx response that can follow a refresh that took effect. */
  function isLost(response: TokenResponse): boolean {
    if (response.status < 500) {
      return false;
    }
    const refused =
      response.status === 503 &&
      errorBody(response).type === "error" &&
      "retry-after" in response.headers;
    return !refused;
  }

  function holdError(
    connectionId: string,
    reason: string,
    newTokens?: ConnectionTokens
  ): RefreshOnHoldError {
    return new RefreshOnHoldError(
      `Connection ${connectionId} is on hold. ${reason} Don't send its refresh token again: ` +
        'that can end the customer\'s link. See "If a refresh fails" in the Linked billing docs.',
      newTokens
    );
  }

  /**
   * Returns a current access token and its expiry time in Unix seconds.
   *
   * Call this from your schedule. Pass force: true to refresh a token that isn't
   * close to its expiry. Throws RefreshOnHoldError when the refresh token must not be
   * sent again, and an Error for a refusal that keeps it.
   */
  function refreshConnection(connectionId: string, { force = false } = {}) {
    // This lock works inside one process only.
    return withConnectionLock(connectionId, async () => {
      const tokens = await loadTokens(connectionId);
      if (tokens.onHold) {
        throw holdError(connectionId, `Reason: ${tokens.holdReason}.`);
      }
      if (!force && tokens.expiresAt - Date.now() / 1000 > REFRESH_MARGIN_SECONDS) {
        return { accessToken: tokens.accessToken, expiresAt: tokens.expiresAt };
      }
      const body = JSON.stringify({
        grant_type: "refresh_token",
        refresh_token: tokens.refreshToken,
        client_id: CLIENT_ID,
        client_assertion_type: JWT_BEARER,
        client_assertion: await clientAssertion()
      });
      // Hold first, so that the hold stays if the process stops mid-refresh.
      const held: ConnectionTokens = { ...tokens, onHold: true, holdReason: "lost" };
      await saveTokens(connectionId, held);
      const issuedAt = Math.floor(Date.now() / 1000);
      const started = performance.now();
      // Don't add retries: a late retry ends the customer's link.
      let response: TokenResponse | undefined;
      try {
        response = await post(body);
      } catch (error) {
        if (error instanceof NotSent) {
          // The refresh token never left this process, so take the hold off.
          await saveTokens(connectionId, tokens);
          throw error;
        }
      }
      if (!response || isLost(response)) {
        if (performance.now() - started > SECOND_REQUEST_DEADLINE_MS) {
          throw holdError(connectionId, "A refresh got no usable answer.");
        }
        try {
          response = await post(body);
        } catch {
          throw holdError(connectionId, "Two refreshes got no answer.");
        }
        if (response.status !== 200) {
          throw holdError(connectionId, "The second refresh failed.");
        }
      }
      if (errorBody(response).error === "invalid_grant") {
        await saveTokens(connectionId, { ...held, holdReason: "invalid_grant" });
        throw holdError(connectionId, "The refresh returned invalid_grant.");
      }
      if (response.status !== 200) {
        // A refusal that keeps the refresh token, so take the hold off.
        await saveTokens(connectionId, tokens);
        throw new Error(`Refresh failed: ${response.status} ${response.text}`);
      }
      const answer = JSON.parse(response.text);
      const newTokens: ConnectionTokens = {
        refreshToken: answer.refresh_token,
        accessToken: answer.access_token,
        expiresAt: issuedAt + answer.expires_in,
        refreshExpiresAt: issuedAt + answer.refresh_token_expires_in
      };
      // Retry only the write. Don't refresh again.
      for (let attempt = 0; attempt < 5; attempt++) {
        try {
          await saveTokens(connectionId, newTokens);
          return { accessToken: newTokens.accessToken, expiresAt: newTokens.expiresAt };
        } catch {
          // the write failed
          if (attempt < 4) {
            await new Promise((wake) => setTimeout(wake, 2 ** attempt * 1000));
          }
        }
      }
      throw holdError(
        connectionId,
        "The refresh succeeded, but the new tokens could not be saved.",
        newTokens
      );
    });
  }
  ```

  ```csharp C#
  static partial class Connections
  {
      static readonly ConcurrentDictionary<string, SemaphoreSlim> ConnectionLocks = new();

      static readonly HttpClient Http = new(new SocketsHttpHandler
      {
          ConnectTimeout = TimeSpan.FromSeconds(2),
          AllowAutoRedirect = false,
          PooledConnectionLifetime = TimeSpan.Zero, // a new connection for each request
      })
      { Timeout = Timeout.InfiniteTimeSpan }; // Post sets the 10-second timeout

      static async Task<(HttpResponseMessage? Response, string Body, Exception? Error, bool Connected)> Post(
          string body)
      {
          using var request = new HttpRequestMessage(HttpMethod.Post, TokenUrl)
          {
              Content = new StringContent(body, Encoding.UTF8, "application/json"),
          };
          using var timeout = new CancellationTokenSource(TimeSpan.FromSeconds(10));
          try
          {
              var response = await Http.SendAsync(request, timeout.Token);
              return (response, await response.Content.ReadAsStringAsync(timeout.Token), null, true);
          }
          catch (HttpRequestException e) when (e.HttpRequestError is HttpRequestError.ConnectionError
              or HttpRequestError.NameResolutionError or HttpRequestError.SecureConnectionError)
          {
              return (null, "", e, false);
          }
          catch (TaskCanceledException e) when (!timeout.IsCancellationRequested)
          {
              return (null, "", e, false); // the 2-second connect timeout
          }
          catch (Exception e) when (e is HttpRequestException or TaskCanceledException)
          {
              return (null, "", e, true); // a dropped connection or a timeout
          }
      }

      static JsonElement ErrorBody(string body)
      {
          try
          {
              using var document = JsonDocument.Parse(body);
              var parsed = document.RootElement;
              return parsed.ValueKind == JsonValueKind.Object ? parsed.Clone() : default;
          }
          catch (JsonException)
          {
              return default;
          }
      }

      static string? ErrorField(string body, string name) =>
          ErrorBody(body) is { ValueKind: JsonValueKind.Object } error && error.TryGetProperty(name, out var value)
              ? value.ToString()
              : null;

      /// <summary>True for a 5xx response that can follow a refresh that took effect.</summary>
      static bool IsLost(HttpResponseMessage response, string body)
      {
          if ((int)response.StatusCode < 500) return false;
          var refused = (int)response.StatusCode == 503
              && ErrorField(body, "type") == "error"
              && response.Headers.Contains("retry-after");
          return !refused;
      }

      static RefreshOnHoldException HoldError(string connectionId, string reason) => new(
          $"Connection {connectionId} is on hold. {reason} Don't send its refresh token again: " +
          "that can end the customer's link. See \"If a refresh fails\" in the Linked billing docs.");

      /// <summary>
      /// Returns a current access token and its expiry time in Unix seconds.
      /// Call this from your schedule. Pass force: true to refresh a token that isn't
      /// close to its expiry. Throws RefreshOnHoldException when the refresh token must not be
      /// sent again, and HttpRequestException for a refusal that keeps it.
      /// </summary>
      public static async Task<(string AccessToken, long ExpiresAt)> RefreshConnection(
          string connectionId, bool force = false)
      {
          // This lock works inside one process only.
          var connectionLock = ConnectionLocks.GetOrAdd(connectionId, _ => new SemaphoreSlim(1, 1));
          await connectionLock.WaitAsync();
          try
          {
              var tokens = await LoadTokens(connectionId);
              if (tokens.OnHold) throw HoldError(connectionId, $"Reason: {tokens.HoldReason}.");
              if (!force && tokens.ExpiresAt - DateTimeOffset.UtcNow.ToUnixTimeSeconds() > RefreshMarginSeconds)
              {
                  return (tokens.AccessToken, tokens.ExpiresAt);
              }
              var request = JsonSerializer.Serialize(new Dictionary<string, string>
              {
                  ["grant_type"] = "refresh_token",
                  ["refresh_token"] = tokens.RefreshToken,
                  ["client_id"] = ClientId,
                  ["client_assertion_type"] = JwtBearer,
                  ["client_assertion"] = ClientAssertion(),
              });
              // Hold first, so that the hold stays if the process stops mid-refresh.
              var held = tokens with { OnHold = true, HoldReason = "lost" };
              await SaveTokens(connectionId, held);
              var issuedAt = DateTimeOffset.UtcNow.ToUnixTimeSeconds();
              var started = Stopwatch.StartNew();
              // Don't add retries: a late retry ends the customer's link.
              var (response, body, error, connected) = await Post(request);
              if (!connected)
              {
                  // The refresh token never left this process, so take the hold off.
                  await SaveTokens(connectionId, tokens);
                  throw new HttpRequestException("Couldn't connect to auth.claude.com.", error);
              }
              if (response is null || IsLost(response, body))
              {
                  if (started.Elapsed > SecondRequestDeadline)
                      throw HoldError(connectionId, "A refresh got no usable answer.");
                  (response, body, _, _) = await Post(request);
                  if (response is null) throw HoldError(connectionId, "Two refreshes got no answer.");
                  if ((int)response.StatusCode != 200) throw HoldError(connectionId, "The second refresh failed.");
              }
              if (ErrorField(body, "error") == "invalid_grant")
              {
                  await SaveTokens(connectionId, held with { HoldReason = "invalid_grant" });
                  throw HoldError(connectionId, "The refresh returned invalid_grant.");
              }
              if ((int)response.StatusCode != 200)
              {
                  // A refusal that keeps the refresh token, so take the hold off.
                  await SaveTokens(connectionId, tokens);
                  throw new HttpRequestException($"Refresh failed: {(int)response.StatusCode} {body}",
                      null, response.StatusCode);
              }
              using var document = JsonDocument.Parse(body);
              var answer = document.RootElement;
              var newTokens = new ConnectionTokens(
                  RefreshToken: answer.GetProperty("refresh_token").GetString()!,
                  AccessToken: answer.GetProperty("access_token").GetString()!,
                  ExpiresAt: issuedAt + answer.GetProperty("expires_in").GetInt64(),
                  RefreshExpiresAt: issuedAt + answer.GetProperty("refresh_token_expires_in").GetInt64());
              // Retry only the write. Don't refresh again.
              for (var attempt = 0; attempt < 5; attempt++)
              {
                  try
                  {
                      await SaveTokens(connectionId, newTokens);
                      return (newTokens.AccessToken, newTokens.ExpiresAt);
                  }
                  catch (IOException) // your secret store's error type
                  {
                      if (attempt < 4) await Task.Delay(TimeSpan.FromSeconds(1 << attempt));
                  }
              }
              throw new RefreshOnHoldException(HoldError(connectionId,
                  "The refresh succeeded, but the new tokens could not be saved.").Message)
              { NewTokens = newTokens };
          }
          finally
          {
              connectionLock.Release();
          }
      }
  }
  ```

  ```go Go
  var connectionLocks sync.Map

  type tokenResponse struct {
  	status int
  	header http.Header
  	body   []byte
  }

  // post sends the refresh. connected is false if the request never left.
  func post(body []byte) (response *tokenResponse, connected bool, err error) {
  	request, err := http.NewRequest(http.MethodPost, tokenURL, bytes.NewReader(body))
  	if err != nil {
  		return nil, false, err
  	}
  	request.Header.Set("content-type", "application/json")
  	trace := &httptrace.ClientTrace{GotConn: func(httptrace.GotConnInfo) { connected = true }}
  	request = request.WithContext(httptrace.WithClientTrace(request.Context(), trace))
  	answer, err := httpClient.Do(request)
  	if err != nil {
  		return nil, connected, err
  	}
  	defer answer.Body.Close()
  	data, err := io.ReadAll(answer.Body)
  	if err != nil {
  		return nil, true, err
  	}
  	return &tokenResponse{answer.StatusCode, answer.Header, data}, true, nil
  }

  func errorBody(response *tokenResponse) map[string]any {
  	var body map[string]any
  	if json.Unmarshal(response.body, &body) != nil {
  		return map[string]any{}
  	}
  	return body
  }

  // isLost is true for a 5xx response that can follow a refresh that took effect.
  func isLost(response *tokenResponse) bool {
  	if response.status < 500 {
  		return false
  	}
  	refused := response.status == 503 &&
  		errorBody(response)["type"] == "error" &&
  		response.header.Get("retry-after") != ""
  	return !refused
  }

  func holdError(connectionID, reason string) *RefreshOnHoldError {
  	return &RefreshOnHoldError{Message: fmt.Sprintf("connection %s is on hold. %s Don't send its refresh token "+
  		"again: that can end the customer's link. See \"If a refresh fails\" in the Linked billing docs.",
  		connectionID, reason)}
  }

  // refreshConnection returns a current access token and its expiry time in Unix
  // seconds. Call it from your schedule. Pass force=true to refresh a token that
  // isn't close to its expiry. It returns a *RefreshOnHoldError when the refresh
  // token must not be sent again, and another error for a refusal that keeps it.
  func refreshConnection(connectionID string, force bool) (string, int64, error) {
  	// This lock works inside one process only.
  	lock, _ := connectionLocks.LoadOrStore(connectionID, &sync.Mutex{})
  	lock.(*sync.Mutex).Lock()
  	defer lock.(*sync.Mutex).Unlock()

  	tokens, err := loadTokens(connectionID)
  	if err != nil {
  		return "", 0, err
  	}
  	if tokens.OnHold {
  		return "", 0, holdError(connectionID, "Reason: "+tokens.HoldReason+".")
  	}
  	if !force && time.Until(time.Unix(tokens.ExpiresAt, 0)) > refreshMargin {
  		return tokens.AccessToken, tokens.ExpiresAt, nil
  	}
  	assertion, err := clientAssertion()
  	if err != nil {
  		return "", 0, err
  	}
  	body, err := json.Marshal(map[string]string{
  		"grant_type":            "refresh_token",
  		"refresh_token":         tokens.RefreshToken,
  		"client_id":             clientID,
  		"client_assertion_type": jwtBearer,
  		"client_assertion":      assertion,
  	})
  	if err != nil {
  		return "", 0, err
  	}
  	// Hold first, so that the hold stays if the process stops mid-refresh.
  	held := tokens
  	held.OnHold, held.HoldReason = true, "lost"
  	if err := saveTokens(connectionID, held); err != nil {
  		return "", 0, err
  	}
  	issuedAt := time.Now().Unix()
  	started := time.Now()
  	// Don't add retries: a late retry ends the customer's link.
  	response, connected, err := post(body)
  	if err != nil && !connected {
  		// The refresh token never left this process, so take the hold off.
  		if saveErr := saveTokens(connectionID, tokens); saveErr != nil {
  			return "", 0, saveErr
  		}
  		return "", 0, err
  	}
  	if err != nil || isLost(response) {
  		if time.Since(started) > secondRequestDeadline {
  			return "", 0, holdError(connectionID, "A refresh got no usable answer.")
  		}
  		if response, _, err = post(body); err != nil {
  			return "", 0, holdError(connectionID, "Two refreshes got no answer.")
  		}
  		if response.status != 200 {
  			return "", 0, holdError(connectionID, "The second refresh failed.")
  		}
  	}
  	if errorBody(response)["error"] == "invalid_grant" {
  		held.HoldReason = "invalid_grant"
  		if err := saveTokens(connectionID, held); err != nil {
  			return "", 0, err
  		}
  		return "", 0, holdError(connectionID, "The refresh returned invalid_grant.")
  	}
  	if response.status != 200 {
  		// A refusal that keeps the refresh token, so take the hold off.
  		if err := saveTokens(connectionID, tokens); err != nil {
  			return "", 0, err
  		}
  		return "", 0, fmt.Errorf("refresh failed: %d %s", response.status, response.body)
  	}
  	var answer struct {
  		AccessToken           string `json:"access_token"`
  		RefreshToken          string `json:"refresh_token"`
  		ExpiresIn             int64  `json:"expires_in"`
  		RefreshTokenExpiresIn int64  `json:"refresh_token_expires_in"`
  	}
  	if err := json.Unmarshal(response.body, &answer); err != nil {
  		return "", 0, holdError(connectionID, "The refresh answer could not be read.")
  	}
  	tokens = ConnectionTokens{
  		RefreshToken:     answer.RefreshToken,
  		AccessToken:      answer.AccessToken,
  		ExpiresAt:        issuedAt + answer.ExpiresIn,
  		RefreshExpiresAt: issuedAt + answer.RefreshTokenExpiresIn,
  	}
  	// Retry only the write. Don't refresh again.
  	for attempt := range 5 {
  		if err := saveTokens(connectionID, tokens); err == nil {
  			return tokens.AccessToken, tokens.ExpiresAt, nil
  		}
  		if attempt < 4 {
  			time.Sleep(time.Second << attempt)
  		}
  	}
  	hold := holdError(connectionID, "The refresh succeeded, but the new tokens could not be saved.")
  	hold.NewTokens = &tokens
  	return "", 0, hold
  }
  ```

  ```java Java
  final Map<String, ReentrantLock> connectionLocks = new ConcurrentHashMap<>();
  final ObjectMapper mapper = new ObjectMapper();
  final HttpClient http = HttpClient.newBuilder()
      .connectTimeout(Duration.ofSeconds(2))
      .followRedirects(HttpClient.Redirect.NEVER)
      .build();

  HttpResponse<String> post(String body) throws IOException, InterruptedException {
      var request = HttpRequest.newBuilder(TOKEN_URL)
          .header("content-type", "application/json")
          .timeout(Duration.ofSeconds(10))
          .POST(HttpRequest.BodyPublishers.ofString(body))
          .build();
      return http.send(request, HttpResponse.BodyHandlers.ofString());
  }

  JsonNode errorBody(HttpResponse<String> response) {
      try {
          return mapper.readTree(response.body());
      } catch (IOException _) {
          return mapper.createObjectNode();
      }
  }

  /** True for a 5xx response that can follow a refresh that took effect. */
  boolean isLost(HttpResponse<String> response) {
      if (response.statusCode() < 500) {
          return false;
      }
      boolean refused = response.statusCode() == 503
          && errorBody(response).path("type").asText().equals("error")
          && response.headers().firstValue("retry-after").isPresent();
      return !refused;
  }

  RefreshOnHoldException holdError(String connectionId, String reason) {
      return new RefreshOnHoldException("Connection " + connectionId + " is on hold. " + reason
          + " Don't send its refresh token again: that can end the customer's link."
          + " See \"If a refresh fails\" in the Linked billing docs.");
  }

  /**
   * Returns a current access token and its expiry time in Unix seconds.
   * Call this from your schedule. Pass force = true to refresh a token that isn't
   * close to its expiry. Throws RefreshOnHoldException when the refresh token must not be
   * sent again, and IOException for a refusal that keeps it.
   */
  AccessToken refreshConnection(String connectionId, boolean force)
          throws IOException, InterruptedException {
      // This lock works inside one process only.
      var lock = connectionLocks.computeIfAbsent(connectionId, id -> new ReentrantLock());
      lock.lock();
      try {
          var tokens = loadTokens(connectionId);
          if (tokens.onHold()) {
              throw holdError(connectionId, "Reason: " + tokens.holdReason() + ".");
          }
          if (!force && tokens.expiresAt() - Instant.now().getEpochSecond() > REFRESH_MARGIN_SECONDS) {
              return new AccessToken(tokens.accessToken(), tokens.expiresAt());
          }
          var request = mapper.createObjectNode()
              .put("grant_type", "refresh_token")
              .put("refresh_token", tokens.refreshToken())
              .put("client_id", CLIENT_ID)
              .put("client_assertion_type", JWT_BEARER)
              .put("client_assertion", clientAssertion())
              .toString();
          // Hold first, so that the hold stays if the process stops mid-refresh.
          var held = tokens.withHold("lost");
          saveTokens(connectionId, held);
          long issuedAt = Instant.now().getEpochSecond();
          long started = System.nanoTime();
          // Don't add retries: a late retry ends the customer's link.
          HttpResponse<String> response = null;
          try {
              response = post(request);
          } catch (ConnectException | HttpConnectTimeoutException | SSLHandshakeException e) {
              // The refresh token never left this process, so take the hold off.
              saveTokens(connectionId, tokens);
              throw e;
          } catch (IOException _) {
              // The connection dropped, or no answer came in time.
          }
          if (response == null || isLost(response)) {
              if (Duration.ofNanos(System.nanoTime() - started).compareTo(SECOND_REQUEST_DEADLINE) > 0) {
                  throw holdError(connectionId, "A refresh got no usable answer.");
              }
              try {
                  response = post(request);
              } catch (IOException _) {
                  throw holdError(connectionId, "Two refreshes got no answer.");
              }
              if (response.statusCode() != 200) {
                  throw holdError(connectionId, "The second refresh failed.");
              }
          }
          if (errorBody(response).path("error").asText().equals("invalid_grant")) {
              saveTokens(connectionId, held.withHold("invalid_grant"));
              throw holdError(connectionId, "The refresh returned invalid_grant.");
          }
          if (response.statusCode() != 200) {
              // A refusal that keeps the refresh token, so take the hold off.
              saveTokens(connectionId, tokens);
              throw new IOException("Refresh failed: " + response.statusCode() + " " + response.body());
          }
          var answer = mapper.readTree(response.body());
          var newTokens = new ConnectionTokens(
              answer.get("refresh_token").asText(),
              answer.get("access_token").asText(),
              issuedAt + answer.get("expires_in").asLong(),
              issuedAt + answer.get("refresh_token_expires_in").asLong(),
              false,
              null);
          // Retry only the write. Don't refresh again.
          for (int attempt = 0; attempt < 5; attempt++) {
              try {
                  saveTokens(connectionId, newTokens);
                  return new AccessToken(newTokens.accessToken(), newTokens.expiresAt());
              } catch (IOException _) { // your secret store's error type
                  if (attempt < 4) {
                      Thread.sleep(Duration.ofSeconds(1L << attempt));
                  }
              }
          }
          var error = holdError(connectionId, "The refresh succeeded, but the new tokens could not be saved.");
          error.newTokens = newTokens;
          throw error;
      } finally {
          lock.unlock();
      }
  }
  ```

  ```php PHP
  /**
   * Sends the refresh. Returns a string, curl's error, when the request never left this process.
   *
   * @return array{status: int, headers: list<string>, body: string}|false|string false: no answer
   */
  function post(string $body): array|false|string
  {
      $headers = [];
      $curl = curl_init(TOKEN_URL);
      curl_setopt_array($curl, [
          CURLOPT_POST => true,
          CURLOPT_POSTFIELDS => $body,
          CURLOPT_HTTPHEADER => ['content-type: application/json'],
          CURLOPT_RETURNTRANSFER => true,
          CURLOPT_CONNECTTIMEOUT => 2,
          CURLOPT_TIMEOUT => 10,
          CURLOPT_FOLLOWLOCATION => false,
          CURLOPT_FORBID_REUSE => true, // a new connection for each request
          CURLOPT_HEADERFUNCTION => function ($curl, string $line) use (&$headers): int {
              $headers[] = strtolower(trim($line));
              return strlen($line);
          },
      ]);
      $text = curl_exec($curl);
      if (!is_string($text)) {
          // No TLS connection yet means that nothing was sent.
          return curl_getinfo($curl, CURLINFO_APPCONNECT_TIME_T) > 0 ? false : curl_error($curl);
      }
      return ['status' => curl_getinfo($curl, CURLINFO_RESPONSE_CODE), 'headers' => $headers, 'body' => $text];
  }

  /**
   * @param array{status: int, headers: list<string>, body: string} $response
   * @return array<mixed>
   */
  function errorBody(array $response): array
  {
      $body = json_decode($response['body'], associative: true);
      return is_array($body) ? $body : [];
  }

  /**
   * True for a 5xx response that can follow a refresh that took effect.
   *
   * @param array{status: int, headers: list<string>, body: string} $response
   */
  function isLost(array $response): bool
  {
      if ($response['status'] < 500) {
          return false;
      }
      $refused = $response['status'] === 503
          && (errorBody($response)['type'] ?? null) === 'error'
          && preg_grep('/^retry-after:/', $response['headers']);
      return !$refused;
  }

  function holdError(string $connectionId, string $reason): RefreshOnHoldException
  {
      return new RefreshOnHoldException(
          "Connection {$connectionId} is on hold. {$reason} Don't send its refresh token again: "
          . "that can end the customer's link. See \"If a refresh fails\" in the Linked billing docs."
      );
  }

  /**
   * Returns a current access token and its expiry time in Unix seconds.
   *
   * Call this from your schedule. Pass force: true to refresh a token that isn't
   * close to its expiry. Throws RefreshOnHoldException when the refresh token must not be
   * sent again, and \RuntimeException for a refusal that keeps it.
   *
   * @return array{string, int}
   */
  function refreshConnection(string $connectionId, bool $force = false): array
  {
      // This lock works on one machine only.
      $lock = fopen(sys_get_temp_dir() . '/refresh-' . hash('sha256', $connectionId) . '.lock', 'c')
          ?: throw new \RuntimeException('Cannot open the lock file');
      flock($lock, LOCK_EX);
      try {
          $tokens = loadTokens($connectionId);
          if ($tokens->onHold) {
              throw holdError($connectionId, "Reason: {$tokens->holdReason}.");
          }
          if (!$force && $tokens->expiresAt - time() > REFRESH_MARGIN_SECONDS) {
              return [$tokens->accessToken, $tokens->expiresAt];
          }
          $request = json_encode([
              'grant_type' => 'refresh_token',
              'refresh_token' => $tokens->refreshToken,
              'client_id' => CLIENT_ID,
              'client_assertion_type' => JWT_BEARER,
              'client_assertion' => clientAssertion(),
          ], JSON_THROW_ON_ERROR);
          // Hold first, so that the hold stays if the process stops mid-refresh.
          $held = $tokens->withHold('lost');
          saveTokens($connectionId, $held);
          $issuedAt = time();
          $started = hrtime(true);
          // Don't add retries: a late retry ends the customer's link.
          $response = post($request);
          if (is_string($response)) {
              // The refresh token never left this process, so take the hold off.
              saveTokens($connectionId, $tokens);
              throw new \RuntimeException("Could not connect to auth.claude.com: {$response}");
          }
          if ($response === false || isLost($response)) {
              if ((hrtime(true) - $started) / 1e9 > SECOND_REQUEST_DEADLINE_SECONDS) {
                  throw holdError($connectionId, 'A refresh got no usable answer.');
              }
              $response = post($request);
              if (!is_array($response)) {
                  throw holdError($connectionId, 'Two refreshes got no answer.');
              }
              if ($response['status'] !== 200) {
                  throw holdError($connectionId, 'The second refresh failed.');
              }
          }
          if ((errorBody($response)['error'] ?? null) === 'invalid_grant') {
              saveTokens($connectionId, $held->withHold('invalid_grant'));
              throw holdError($connectionId, 'The refresh returned invalid_grant.');
          }
          if ($response['status'] !== 200) {
              // A refusal that keeps the refresh token, so take the hold off.
              saveTokens($connectionId, $tokens);
              throw new \RuntimeException("Refresh failed: {$response['status']} {$response['body']}");
          }
          /**
           * @var array{
           *     access_token: string,
           *     refresh_token: string,
           *     expires_in: int,
           *     refresh_token_expires_in: int,
           * } $answer
           */
          $answer = json_decode($response['body'], associative: true, flags: JSON_THROW_ON_ERROR);
          $newTokens = new ConnectionTokens(
              refreshToken: $answer['refresh_token'],
              accessToken: $answer['access_token'],
              expiresAt: $issuedAt + $answer['expires_in'],
              refreshExpiresAt: $issuedAt + $answer['refresh_token_expires_in'],
          );
          // Retry only the write. Don't refresh again.
          for ($attempt = 0; $attempt < 5; $attempt++) {
              try {
                  saveTokens($connectionId, $newTokens);
                  return [$newTokens->accessToken, $newTokens->expiresAt];
              } catch (\RuntimeException) { // your secret store's error type
                  if ($attempt < 4) {
                      sleep(2 ** $attempt);
                  }
              }
          }
          $error = holdError($connectionId, 'The refresh succeeded, but the new tokens could not be saved.');
          $error->newTokens = $newTokens;
          throw $error;
      } finally {
          flock($lock, LOCK_UN);
          fclose($lock);
      }
  }
  ```

  ```ruby Ruby
  CONNECTION_LOCKS = Hash.new { |locks, connection_id| locks[connection_id] = Mutex.new }
  LOCKS_GUARD = Mutex.new

  # Raises before the request leaves if it can't connect.
  def open_connection
    Net::HTTP.start(TOKEN_URL.host, TOKEN_URL.port, use_ssl: true,
      open_timeout: 2, read_timeout: 10, write_timeout: 10, max_retries: 0)
  end

  def post(http, body)
    http.post(TOKEN_URL.path, body, "content-type" => "application/json")
  ensure
    http.finish
  end

  def error_body(response)
    body = JSON.parse(response.body.to_s)
    body.is_a?(Hash) ? body : {}
  rescue JSON::ParserError
    {}
  end

  # True for a 5xx response that can follow a refresh that took effect.
  def lost?(response)
    return false if response.code.to_i < 500

    refused = response.code == "503" &&
      error_body(response)["type"] == "error" &&
      response.key?("retry-after")
    !refused
  end

  def hold_error(connection_id, reason)
    RefreshOnHoldError.new(
      "Connection #{connection_id} is on hold. #{reason} Don't send its refresh token again: " \
      "that can end the customer's link. See \"If a refresh fails\" in the Linked billing docs."
    )
  end

  # Returns a current access token and its expiry time in Unix seconds.
  #
  # Call this from your schedule. Pass force: true to refresh a token that isn't
  # close to its expiry. Raises RefreshOnHoldError when the refresh token must not be
  # sent again, and RuntimeError for a refusal that keeps it.
  def refresh_connection(connection_id, force: false)
    # This lock works inside one process only.
    LOCKS_GUARD.synchronize { CONNECTION_LOCKS[connection_id] }.synchronize do
      tokens = load_tokens(connection_id)
      raise hold_error(connection_id, "Reason: #{tokens.hold_reason}.") if tokens.on_hold
      if !force && tokens.expires_at - Time.now.to_i > REFRESH_MARGIN_SECONDS
        return tokens.access_token, tokens.expires_at
      end

      request = {
        grant_type: "refresh_token",
        refresh_token: tokens.refresh_token,
        client_id: CLIENT_ID,
        client_assertion_type: JWT_BEARER,
        client_assertion:
      }.to_json
      # Hold first, so that the hold stays if the process stops mid-refresh.
      held = tokens.with(on_hold: true, hold_reason: "lost")
      save_tokens(connection_id, held)
      issued_at = Time.now.to_i
      started = Process.clock_gettime(Process::CLOCK_MONOTONIC)
      # Don't add retries: a late retry ends the customer's link.
      begin
        http = open_connection
      rescue
        # The refresh token never left this process, so take the hold off.
        save_tokens(connection_id, tokens)
        raise
      end
      begin
        response = post(http, request)
        lost = lost?(response)
      rescue
        lost = true
      end
      if lost
        if Process.clock_gettime(Process::CLOCK_MONOTONIC) - started > SECOND_REQUEST_DEADLINE_SECONDS
          raise hold_error(connection_id, "A refresh got no usable answer.")
        end
        begin
          response = post(open_connection, request)
        rescue
          raise hold_error(connection_id, "Two refreshes got no answer.")
        end
        raise hold_error(connection_id, "The second refresh failed.") unless response.code == "200"
      end
      if error_body(response)["error"] == "invalid_grant"
        save_tokens(connection_id, held.with(hold_reason: "invalid_grant"))
        raise hold_error(connection_id, "The refresh returned invalid_grant.")
      end
      unless response.code == "200"
        # A refusal that keeps the refresh token, so take the hold off.
        save_tokens(connection_id, tokens)
        raise "Refresh failed: #{response.code} #{response.body}"
      end
      body = JSON.parse(response.body)
      tokens = ConnectionTokens.new(
        refresh_token: body.fetch("refresh_token"),
        access_token: body.fetch("access_token"),
        expires_at: issued_at + body.fetch("expires_in"),
        refresh_expires_at: issued_at + body.fetch("refresh_token_expires_in")
      )
      # Retry only the write. Don't refresh again.
      5.times do |attempt|
        save_tokens(connection_id, tokens)
        return tokens.access_token, tokens.expires_at
      rescue IOError, SystemCallError # your secret store's error types
        sleep(2**attempt) if attempt < 4
      end
      error = hold_error(connection_id, "The refresh succeeded, but the new tokens could not be saved.")
      error.new_tokens = tokens
      raise error
    end
  end
  ```

  ```rust Rust
  static LOCKS: LazyLock<Mutex<HashMap<String, Arc<Mutex<()>>>>> = LazyLock::new(Mutex::default);

  async fn connection_lock(connection_id: &str) -> Arc<Mutex<()>> {
      let mut locks = LOCKS.lock().await;
      locks.entry(connection_id.to_owned()).or_default().clone()
  }

  #[derive(serde::Deserialize)]
  struct TokenResponse {
      refresh_token: String,
      access_token: String,
      expires_in: u64,
      refresh_token_expires_in: u64,
  }

  struct Reply {
      status: StatusCode,
      has_retry_after: bool,
      body: Value,
  }

  impl Reply {
      /// True for a 5xx response that can follow a refresh that took effect.
      fn is_lost(&self) -> bool {
          let refused = self.status == StatusCode::SERVICE_UNAVAILABLE
              && self.body["type"] == "error"
              && self.has_retry_after;
          self.status.is_server_error() && !refused
      }
  }

  async fn send_refresh(http: &reqwest::Client, request: &Value) -> reqwest::Result<Reply> {
      let response = http.post(TOKEN_URL).json(request).send().await?;
      Ok(Reply {
          status: response.status(),
          has_retry_after: response.headers().contains_key("retry-after"),
          body: serde_json::from_slice(&response.bytes().await?).unwrap_or_default(),
      })
  }

  /// Returns a current access token and its expiry time in Unix seconds.
  ///
  /// Call this from your schedule. Set `force` to refresh a token that isn't close to its expiry.
  /// Fails with `RefreshOnHoldError` when the refresh token must not be sent again, and with
  /// another error for a refusal that keeps it.
  async fn refresh_connection(connection_id: &str, force: bool) -> Result<(String, u64)> {
      let hold_error = |reason: &str| RefreshOnHoldError {
          connection_id: connection_id.to_owned(),
          reason: reason.to_owned(),
          new_tokens: None,
      };

      // This lock works inside one process only.
      let _guard = connection_lock(connection_id).await.lock_owned().await;
      let tokens = load_tokens(connection_id).await?;
      ensure!(
          !tokens.on_hold,
          hold_error(&format!(
              "Reason: {:?}.",
              tokens.hold_reason.unwrap_or(HoldReason::Lost)
          ))
      );
      if !force && tokens.expires_at > UNIX_EPOCH.elapsed()?.as_secs() + REFRESH_MARGIN_SECONDS {
          return Ok((tokens.access_token, tokens.expires_at));
      }

      // Don't add retries: a late retry ends the customer's link.
      let http = reqwest::Client::builder()
          .retry(retry::never())
          .redirect(redirect::Policy::none())
          .connect_timeout(CONNECT_TIMEOUT)
          .timeout(REQUEST_TIMEOUT)
          .build()?;
      let request = json!({
          "grant_type": "refresh_token",
          "refresh_token": tokens.refresh_token,
          "client_id": CLIENT_ID,
          "client_assertion_type": JWT_BEARER,
          "client_assertion": client_assertion().await?,
      });

      // Hold first, so that the hold stays if the process stops mid-refresh.
      let held = |reason| ConnectionTokens {
          on_hold: true,
          hold_reason: Some(reason),
          ..tokens.clone()
      };
      save_tokens(connection_id, &held(HoldReason::Lost)).await?;

      let issued_at = UNIX_EPOCH.elapsed()?.as_secs();
      let started = Instant::now();
      let reply = match send_refresh(&http, &request).await {
          Ok(reply) if !reply.is_lost() => reply,
          Err(error) if error.is_connect() => {
              // The refresh token never left this process, so take the hold off.
              save_tokens(connection_id, &tokens).await?;
              bail!(error);
          }
          _ if started.elapsed() > SECOND_REQUEST_DEADLINE => {
              bail!(hold_error("A refresh got no usable answer."));
          }
          _ => match send_refresh(&http, &request).await {
              Ok(reply) if reply.status == StatusCode::OK => reply,
              Ok(_) => bail!(hold_error("The second refresh failed.")),
              Err(_) => bail!(hold_error("Two refreshes got no answer.")),
          },
      };
      if reply.body["error"] == "invalid_grant" {
          save_tokens(connection_id, &held(HoldReason::InvalidGrant)).await?;
          bail!(hold_error("The refresh returned invalid_grant."));
      }
      if reply.status != StatusCode::OK {
          // A refusal that keeps the refresh token, so take the hold off.
          save_tokens(connection_id, &tokens).await?;
          bail!("Refresh failed: {}", reply.status);
      }

      let body: TokenResponse = serde_json::from_value(reply.body)
          .map_err(|_| hold_error("The refresh answer could not be read."))?;
      let tokens = ConnectionTokens {
          refresh_token: body.refresh_token,
          access_token: body.access_token,
          expires_at: issued_at + body.expires_in,
          refresh_expires_at: issued_at + body.refresh_token_expires_in,
          on_hold: false,
          hold_reason: None,
      };
      // Retry only the write. Don't refresh again.
      for attempt in 0..5 {
          if save_tokens(connection_id, &tokens).await.is_ok() {
              return Ok((tokens.access_token, tokens.expires_at));
          }
          if attempt < 4 {
              sleep(Duration::from_secs(2_u64.pow(attempt))).await;
          }
      }
      let mut error = hold_error("The refresh succeeded, but the new tokens could not be saved.");
      error.new_tokens = Some(tokens);
      Err(error.into())
  }
  ```
</CodeGroup>

### If an API key can reach the process

This section is only for a process where `ANTHROPIC_API_KEY` might be set beside a customer’s access token. These clients send the key in place of the token:

* the `ant` CLI
* an SDK client that reads the token from `ANTHROPIC_AUTH_TOKEN`

An SDK client given the token when you build it sends only the token. Other clients can send both. The key still wins, except on the Models endpoints, where the request can be refused. When the key goes out, the Claude API authenticates the request with it, so the request isn’t limited to that customer.

As a guard in such a process, send each request with the `anthropic-user-profile-id` header, `billing_policy` with `bill_to: "user_profile"`, and the `user-profiles-billing-2026-10-01` beta header. Then, a request that goes out with the key has one of these outcomes:

* **With the header and `bill_to: "user_profile"`:** It fails, or it bills the customer the header names.
* **With the header alone, or with neither:** Anthropic bills it to you.

### When you write each new access token to a sandbox

Your back end sends each new token to code in the sandbox, over a channel that you build. That code runs as the agent’s user and writes the token into a `credentials` directory with mode `0700`. It writes a new file with mode `0600` and renames it over the old one, so that the agent never reads half a file. This function does that:

<CodeGroup exclude="shell:cURL, shell:CLI">
  <CodeGroupItem language="cURL">
    Write the file with your application’s code, running in the sandbox as the agent’s user.
  </CodeGroupItem>

  <CodeGroupItem language="CLI">
    Write the file with your application’s code, running in the sandbox as the agent’s user.
  </CodeGroupItem>

  ```python Python
  import json
  import os
  import tempfile
  from pathlib import Path


  def write_credentials_file(
      config_dir: Path, profile: str, token: str, expires_at: int
  ) -> None:
      """Run this in the sandbox, as the agent's user."""
      credentials_dir = config_dir / "credentials"
      credentials_dir.mkdir(mode=0o700, parents=True, exist_ok=True)
      body = {"type": "oauth_token", "access_token": token, "expires_at": expires_at}
      handle, temporary_path = tempfile.mkstemp(dir=credentials_dir)  # mode 0600
      with os.fdopen(handle, "w") as temporary_file:
          json.dump(body, temporary_file)
      os.replace(temporary_path, credentials_dir / f"{profile}.json")
  ```

  ```typescript TypeScript
  import { mkdir, rename, writeFile } from "node:fs/promises";
  import { join } from "node:path";

  /** Run this in the sandbox, as the agent's user. */
  async function writeCredentialsFile(
    configDir: string,
    profile: string,
    token: string,
    expiresAt: number
  ) {
    const credentialsDir = join(configDir, "credentials");
    await mkdir(credentialsDir, { mode: 0o700, recursive: true });
    const body = { type: "oauth_token", access_token: token, expires_at: expiresAt };
    const temporaryPath = join(credentialsDir, `.${crypto.randomUUID()}.tmp`);
    await writeFile(temporaryPath, JSON.stringify(body), { mode: 0o600, flag: "wx" });
    await rename(temporaryPath, join(credentialsDir, `${profile}.json`));
  }
  ```

  ```csharp C#
  using System.Text.Json;

  /// <summary>Run this in the sandbox, as the agent's user.</summary>
  static void WriteCredentialsFile(string configDir, string profile, string token, long expiresAt)
  {
      var credentialsDir = Path.Combine(configDir, "credentials");
      Directory.CreateDirectory(credentialsDir, UnixFileMode.UserRead | UnixFileMode.UserWrite | UnixFileMode.UserExecute);
      var body = new Dictionary<string, object>
      {
          ["type"] = "oauth_token",
          ["access_token"] = token,
          ["expires_at"] = expiresAt,
      };
      var temporaryPath = Path.Combine(credentialsDir, $".{Guid.NewGuid()}.tmp");
      using (var temporaryFile = new FileStream(temporaryPath, new FileStreamOptions
      {
          Mode = FileMode.CreateNew,
          Access = FileAccess.Write,
          UnixCreateMode = UnixFileMode.UserRead | UnixFileMode.UserWrite,
      }))
      {
          JsonSerializer.Serialize(temporaryFile, body);
      }
      File.Move(temporaryPath, Path.Combine(credentialsDir, $"{profile}.json"), overwrite: true);
  }
  ```

  ```go Go
  import (
  	"encoding/json"
  	"os"
  	"path/filepath"
  )

  // writeCredentialsFile runs in the sandbox, as the agent's user.
  func writeCredentialsFile(configDir, profile, token string, expiresAt int64) error {
  	credentialsDir := filepath.Join(configDir, "credentials")
  	if err := os.MkdirAll(credentialsDir, 0o700); err != nil {
  		return err
  	}
  	body, err := json.Marshal(map[string]any{"type": "oauth_token", "access_token": token, "expires_at": expiresAt})
  	if err != nil {
  		return err
  	}
  	temporaryFile, err := os.CreateTemp(credentialsDir, ".tmp-*") // mode 0600
  	if err != nil {
  		return err
  	}
  	defer os.Remove(temporaryFile.Name()) // does nothing once the rename is done
  	if _, err := temporaryFile.Write(body); err != nil {
  		temporaryFile.Close()
  		return err
  	}
  	if err := temporaryFile.Close(); err != nil {
  		return err
  	}
  	return os.Rename(temporaryFile.Name(), filepath.Join(credentialsDir, profile+".json"))
  }
  ```

  ```java Java
  import module java.base;
  import com.fasterxml.jackson.databind.ObjectMapper; // Jackson comes with the Anthropic SDK

  /** Run this in the sandbox, as the agent's user. */
  void writeCredentialsFile(Path configDir, String profile, String token, long expiresAt) throws IOException {
      var credentialsDir = Files.createDirectories(configDir.resolve("credentials"),
          PosixFilePermissions.asFileAttribute(PosixFilePermissions.fromString("rwx------")));
      var body = Map.of("type", "oauth_token", "access_token", token, "expires_at", expiresAt);
      var temporaryPath = Files.createTempFile(credentialsDir, ".", ".tmp"); // mode 0600
      Files.writeString(temporaryPath, new ObjectMapper().writeValueAsString(body));
      Files.move(temporaryPath, credentialsDir.resolve(profile + ".json"),
          StandardCopyOption.ATOMIC_MOVE, StandardCopyOption.REPLACE_EXISTING);
  }
  ```

  ```php PHP
  /** Run this in the sandbox, as the agent's user. */
  function writeCredentialsFile(string $configDir, string $profile, string $token, int $expiresAt): void
  {
      $credentialsDir = "{$configDir}/credentials";
      if (!is_dir($credentialsDir) && !mkdir($credentialsDir, 0700, recursive: true)) {
          throw new \RuntimeException("Cannot create {$credentialsDir}");
      }
      $credentials = ['type' => 'oauth_token', 'access_token' => $token, 'expires_at' => $expiresAt];
      $body = json_encode($credentials, JSON_THROW_ON_ERROR);
      $temporaryPath = tempnam($credentialsDir, '.tmp'); // mode 0600
      if ($temporaryPath === false || dirname($temporaryPath) !== realpath($credentialsDir)) {
          throw new \RuntimeException("Cannot create a file in {$credentialsDir}"); // tempnam can fall back to /tmp
      }
      $finalPath = "{$credentialsDir}/{$profile}.json";
      if (file_put_contents($temporaryPath, $body) === false || !rename($temporaryPath, $finalPath)) {
          throw new \RuntimeException("Cannot write the credentials for {$profile}");
      }
  }
  ```

  ```ruby Ruby
  require "fileutils"
  require "json"
  require "tempfile"

  # Run this in the sandbox, as the agent's user.
  def write_credentials_file(config_dir, profile, token, expires_at)
    credentials_dir = File.join(config_dir, "credentials")
    FileUtils.mkdir_p(credentials_dir, mode: 0o700)
    body = { type: "oauth_token", access_token: token, expires_at: }
    temporary_file = Tempfile.create(".tmp", credentials_dir) # mode 0600
    temporary_file.write(body.to_json)
    temporary_file.close
    File.rename(temporary_file.path, File.join(credentials_dir, "#{profile}.json"))
  end
  ```

  ```rust Rust
  use std::{fs::DirBuilder, io, os::unix::fs::DirBuilderExt, path::Path};

  use serde_json::json;
  use tempfile::NamedTempFile;

  /// Run this in the sandbox, as the agent's user.
  fn write_credentials_file(
      config_dir: &Path,
      profile: &str,
      token: &str,
      expires_at: u64,
  ) -> io::Result<()> {
      let credentials_dir = config_dir.join("credentials");
      DirBuilder::new()
          .mode(0o700)
          .recursive(true)
          .create(&credentials_dir)?;
      let body = json!({ "type": "oauth_token", "access_token": token, "expires_at": expires_at });
      let temporary_file = NamedTempFile::new_in(&credentials_dir)?; // mode 0600
      serde_json::to_writer(&temporary_file, &body)?;
      temporary_file.persist(credentials_dir.join(format!("{profile}.json")))?;
      Ok(())
  }
  ```
</CodeGroup>

Within a few minutes of a refresh, a request with the earlier token gets a `401`. The client can then read the file again and send the request with the new token. With the TypeScript or C# SDK on its own, that one request fails instead. Send it once more: the next request uses the new token. The SDK also reads the file again in the last 2 minutes before `expires_at`, or in the last 30 seconds in Java.

### For agents

* When you refresh, don’t send a `scope` parameter.
* For every refresh, read the client assertion again from its file.
* When you store new tokens, count their expiry times from when you sent the refresh, using `expires_in` and `refresh_token_expires_in`.
* When a suspension ends, clear `on_hold` (typescript, java, php: `onHold`; csharp, go: `OnHold`) only if its `hold_reason` (typescript, java, php: `holdReason`; csharp, go: `HoldReason`) is `invalid_grant`.
* When you write a sandbox’s credentials file, write a token that has more than 30 seconds left before its `expires_at`.

## Next steps

<CardGroup cols={2}>
  <Card title="Test and publish your app" icon="rocket" href="https://platform.claude.com/docs/en/manage-claude/oauth-apps/linked-billing/test-and-publish">
    Add test users, publish your app, and change or delete it
  </Card>

  <Card title="What your customers see" icon="browser" href="https://platform.claude.com/docs/en/manage-claude/oauth-apps/linked-billing/what-your-customers-see">
    The approval page, spend caps, and emails that your customers see, so that you can support them
  </Card>
</CardGroup>