---
title: What your customers see
url: https://platform.claude.com/docs/en/manage-claude/oauth-apps/linked-billing/what-your-customers-see
description: "Explain Linked billing to your customers: the approval page, their spend cap for your app, how a connection ends, and the emails they get."
featureMetadata:
  status: beta
  betaHeader: user-profiles-billing-2026-10-01
  supportedModels:
    - claude-fable-5-2
    - claude-mythos-5-2
    - claude-fable-5-1
    - claude-mythos-5-1
    - claude-fable-5
    - claude-mythos-5
    - claude-mythos-preview
    - claude-opus-5-6
    - claude-opus-5-5
    - claude-opus-5
    - claude-sonnet-5-6
    - claude-sonnet-5-5
    - claude-sonnet-5
    - claude-haiku-5-5
    - claude-haiku-4-5-20251001
    - claude-opus-4-8
    - claude-opus-4-7
    - claude-opus-4-6
    - claude-sonnet-4-6
    - claude-opus-4-5-20251101
  supportedPlatforms:
    Claude API:
      availability: beta
      note: Only requests that send `billing_policy` need the beta header.
---

<Warning>
  Claude Platform OAuth is a Beta Service: prerelease software provided under your agreement with Anthropic, such as the [Commercial Terms of Service](https://www.anthropic.com/legal/commercial-terms), and the [Service Specific Terms](https://www.anthropic.com/legal/service-specific-terms). Endpoints, parameters, and behavior can change during the beta. It might not be suitable for production use.
</Warning>

With [Linked billing](https://platform.claude.com/docs/en/manage-claude/oauth-apps/linked-billing), your customers approve your app, set any [spend cap](https://platform.claude.com/docs/en/manage-claude/oauth-apps/linked-billing/what-your-customers-see#spend-caps) for it, and unlink it on Anthropic’s pages, not in your product. Anthropic also sends them emails. Your product and support teams can use this page to explain Linked billing to customers. Your engineers can use it to plan for what your app can’t see.

## How it works

For example, an Admin at Acme approves your app on Claude’s approval page and sets a monthly spend cap of $200 USD for it. Later, Acme can change the cap or unlink your app on its [Linked platforms](https://platform.claude.com/keys/linked-platforms) page. Anthropic emails Acme’s Admin and Billing members when the connection is made and when Acme unlinks your app. It also emails them when spend reaches 80 percent of the cap.

### Approving your app

The approval page is on `auth.claude.com`. It uses whichever Claude account is signed in to the browser and offers only that account’s Claude organizations. The person who approves needs the Admin or Billing role in the organization that they link. Every screen displays your app’s name and has a **Cancel** button:

| Screen | What the person does |
| ----- | ----- |
| **Select an organization** | Selects the Claude organization to link |
| **How it works** | Reads that the organization pays for this usage at its own rates and clicks **Continue** |
| **Set a monthly spend limit** | Enters your app’s spend cap in whole US dollars or clicks **Continue without a limit** and confirms |
| The last screen | Reviews what your app can do, including the cap, and clicks **Link and authorize** |

The approval page skips the **Select an organization** screen if the person belongs to only one Claude Platform organization. An organization that has only a Claude subscription doesn’t count as one. A person who belongs to several can get the screen even when only one of them can link. It then also lists the organizations that can’t link.

On the **Set a monthly spend limit** screen, the amount field starts empty. **Continue without a limit** saves no new cap. A cap that the customer saved earlier for your app still applies. Without one, their [default cap](https://platform.claude.com/docs/en/manage-claude/oauth-apps/linked-billing/what-your-customers-see#spend-caps) applies. Until your app is live, other rules apply: see [Caps while testing](https://platform.claude.com/docs/en/manage-claude/oauth-apps/linked-billing/test-and-publish#caps-while-testing).

After **Link and authorize**, the browser goes back to your app with no confirmation screen.

In these cases, the approval goes differently:

* **The wrong account is signed in:** The person might be signed in with a personal account instead of a work account, for example. The page displays which account is signed in and lets the person switch. Your app can’t choose the account: the OpenID Connect parameters `prompt=select_account` and `login_hint` don’t change it. The page can also ask a signed-in person to sign in again.
* **The account belongs to no Claude Platform organization:** The page offers **Set up Claude Platform**, which opens the Claude Console to create an organization and then returns to the approval. Until that organization has billing set up, requests billed to it get [`user_profile_not_billable`](https://platform.claude.com/docs/en/manage-claude/oauth-apps/linked-billing/errors#user-profile-not-billable).
* **The person has no organization that they can link:** They don’t have the Admin or Billing role in any Claude organization that’s [eligible to link](https://platform.claude.com/docs/en/manage-claude/oauth-apps/linked-billing#eligible-customers), so the page has no organization to offer. If they go back to your app, it receives the `access_denied` error. For its other causes, see [`access_denied` in Linked billing errors](https://platform.claude.com/docs/en/manage-claude/oauth-apps/linked-billing/errors#access-denied).
* **The person clicks Cancel:** No connection is made. When the browser comes back, your app receives `access_denied`.

### After linking

The connection belongs to the customer’s whole Claude organization, not to the person who approved it, so it stays if that person leaves. The customer manages it on the [Linked platforms](https://platform.claude.com/keys/linked-platforms) page in their Claude Console. There, a member with the Admin or Billing role can see what your app has cost this month. They can also set a spend cap for it. To unlink it, they click your app, then **Unlink**, and confirm in the dialog box.

A connection ends in these ways, and some of them email the customer’s Admin and Billing members:

| How the connection ends | Email to the customer |
| ----- | ----- |
| The customer unlinks your app | Yes, without naming who unlinked it |
| Your back end ends the connection through the API | Yes |
| An Admin of your organization unlinks the customer in the Console | No |
| Your back end [reuses a refresh token](https://platform.claude.com/docs/en/manage-claude/oauth-apps/linked-billing/credential-for-each-customer#if-a-refresh-fails) more than 30 seconds after its first use | No |
| You remove the test user who approved it from your app’s **Test users** list | No |
| The customer approves again with other scopes, which replaces the connection with a new one, so the customer stays linked | No |
| You [delete your app](https://platform.claude.com/docs/en/manage-claude/oauth-apps/linked-billing/test-and-publish#delete-the-app), which ends every connection at once | No |

If your app still exists and no new connection replaces the ended one, requests billed to that customer are typically refused within about 10 seconds. The error is [`user_profile_billing_not_authorized`](https://platform.claude.com/docs/en/manage-claude/oauth-apps/linked-billing/errors#user-profile-billing-not-authorized). A request with the ended connection’s access token can get a [`401 authentication_error`](https://platform.claude.com/docs/en/manage-claude/oauth-apps/linked-billing/errors#authentication-error) instead. Their profile reads **Unlinked** on your User profiles page, and you can [link them again with the same profile](https://platform.claude.com/docs/en/manage-claude/oauth-apps/linked-billing/manage-customers#link-a-customer-again).

### Spend caps

Your app’s spend cap is an amount in US dollars that limits what your app can bill a customer each month. The approval page labels it a monthly spend limit. Two other settings are easy to confuse with it:

* **The organization’s Monthly spend limit:** It limits all of the organization’s usage and is set under [Spend limits](https://platform.claude.com/spending/spend-limits). Your app’s cap can be higher than it.
* **The customer’s default cap:** It applies in full to each linked app that has no cap of its own.

Your app’s cap or the organization’s limit can refuse the requests that you bill to the customer, with the [`linked_organization_spend_limit_reached`](https://platform.claude.com/docs/en/manage-claude/oauth-apps/linked-billing/errors#linked-organization-spend-limit-reached) error. So can a lack of [credit that can pay](https://platform.claude.com/docs/en/manage-claude/oauth-apps/linked-billing#which-credits-can-pay). The error doesn’t say which. Your app’s cap works this way:

* Refusals last until 00:00 UTC on the first day of the next month or until the customer raises or removes the cap.
* The cap counts token costs and web search fees at list prices, before any negotiated discount. The customer’s bill can therefore differ from what the cap counts, and a customer with a discount can reach the cap before their bill does.
* The request that crosses the cap is still served, and requests already running finish. The total can therefore end above the cap, by more when many requests run at once.
* A change to the cap takes about a minute to apply. The smallest cap is $0 USD, which refuses every request. The Console takes whole dollars and has no practical maximum once your app is live.
* Anthropic emails the customer’s Admin and Billing members at 80 percent of the cap and again at the cap, except for a $0 USD cap.

On the Linked platforms page, a member with the Admin or Billing role manages caps:

* **Set or change your app’s cap:** Click your app, then **Set spend cap** or **Edit spend cap**.
* **Set a default cap:** Under **Default spend cap**, click **Set default** or **Edit**.
* **Remove your app’s cap:** Click your app, **Edit spend cap**, and then **Remove cap**. Your app then uses the default cap or has no cap.

### Emails

Anthropic emails the customer at these times:

* When linking completes
* When a connection ends in one of the [ways that send email](https://platform.claude.com/docs/en/manage-claude/oauth-apps/linked-billing/what-your-customers-see#after-linking)
* At [80 percent of a cap and at the cap](https://platform.claude.com/docs/en/manage-claude/oauth-apps/linked-billing/what-your-customers-see#spend-caps)

Emails about linking and unlinking link to the customer’s Linked platforms page. Some organizations get no emails at all. Whether linking sends an email depends on the code exchange:

| Event | Email to the customer |
| ----- | ----- |
| Your back end exchanges the code after the customer approves | Yes |
| The customer approves, but your back end never exchanges the code | No |
| The customer approves again while still linked | No |

## Decide how to keep customers informed

Your app can’t see some of what the customer sees, so plan what your product tells them:

* **Unlinks:** Anthropic doesn’t tell you when a customer unlinks: you get no webhook event and no email. [Decide how often to check](https://platform.claude.com/docs/en/manage-claude/oauth-apps/linked-billing/manage-customers#decide-how-often-to-check-link-status) whether customers are still linked.
* **Caps:** You can’t see a customer’s cap or how much of it they’ve used. When requests are refused with `linked_organization_spend_limit_reached`, ask the customer to check their cap for your app, their organization’s **Monthly spend limit**, and their credit.
* **Emails:** Anthropic doesn’t guarantee that an email is sent or delivered. Tell the customer yourself whenever you unlink them, and don’t rely on email to tell them that they’re linked.

## Next steps

<CardGroup cols={2}>
  <Card title="Link your Claude organization button" icon="code" href="https://platform.claude.com/docs/en/manage-claude/oauth-apps/buttons#linked-billing">
    The button’s HTML, CSS, colors, and logo
  </Card>

  <Card title="Link and bill a customer" icon="link" href="https://platform.claude.com/docs/en/manage-claude/oauth-apps/linked-billing/link-and-bill-a-customer">
    Link a customer and bill requests to them, starting with a test customer
  </Card>
</CardGroup>
