---
title: How to sign users in
url: https://platform.claude.com/docs/en/manage-claude/oauth-apps/sign-in-with-claude-flow
description: Add the code that signs users in to your application with Claude.
---

<Warning>
  Signing in with Claude is a Beta Service: prerelease software provided under your agreement with Anthropic, such as the [Commercial Terms of Service](https://www.anthropic.com/legal/commercial-terms), and the [Service Specific Terms](https://www.anthropic.com/legal/service-specific-terms). Endpoints, parameters, and behavior can change during the beta. It might not be suitable for production use.
</Warning>

To [sign users in with Claude](https://platform.claude.com/docs/en/manage-claude/oauth-apps/sign-in-with-claude), your back end does these five steps each time a user clicks your button.

<Frame>
  ![Sequence diagram of Steps 1 to 5: sign-in with PKCE, from the click to linking the account](https://platform.claude.com/docs/images/oauth-apps-sign-in-flow.svg)

  * Participants
    * Browser
    * Your back end
    * auth.claude.com
  * Steps, in order
    * Click the sign-in button
      * From the browser to your back end
    * Step 1
      * Redirect with a code challenge
      * Reply from your back end to the browser
    * Sign in to Claude and approve the app
      * From the browser to auth.claude.com
    * Redirect with the code, state, and iss
      * Reply from auth.claude.com to the browser
    * Deliver the callback
      * From the browser to your back end
    * Step 2
      * Note on your back end
      * Check state and iss
    * Step 3
      * Send the code and code verifier
      * From your back end to auth.claude.com
    * Return the ID token
      * Reply from auth.claude.com to your back end
    * Steps 4 and 5
      * Note on your back end
      * Validate the ID token, then create or link the account
</Frame>

## Before you begin

First, [set up your sign-in app](https://platform.claude.com/docs/en/manage-claude/oauth-apps/sign-in-with-claude-setup) to get your app’s client ID.

The examples authenticate with a client assertion: a short-lived JSON Web Token (JWT) that your identity provider issues. Its `aud` claim must be the **Expected audience** on your app’s **Client authentication** tab.

For where the JWT comes from on your platform, see [Identity providers](https://platform.claude.com/docs/en/manage-claude/workload-identity-federation#identity-providers). Set the `CLIENT_ASSERTION_FILE` environment variable to the path of the file that holds it.

A public client has no client assertion (see [Choose a client type](https://platform.claude.com/docs/en/manage-claude/oauth-apps/sign-in-with-claude-setup#choose-a-client-type)). It leaves out the function that reads the file and the `client_assertion_type` and `client_assertion` fields. An app with a [client secret](https://platform.claude.com/docs/en/manage-claude/oauth-apps/sign-in-with-claude-setup#use-a-client-secret) sends `client_secret` in place of those fields.

No SDK covers `auth.claude.com`, so the examples call it over HTTP. The examples in each language start with this code. It holds your app’s client ID and redirect URI, a function that returns the client assertion, and any helpers:

<CodeGroup exclude="shell:cURL, shell:CLI">
  <CodeGroupItem language="cURL">
    In each request, replace the client ID and redirect URI with your app’s values. Replace `YOUR_CLIENT_ASSERTION_JWT` with the JWT.
  </CodeGroupItem>

  <CodeGroupItem language="CLI">
    The `ant` CLI has no command for `auth.claude.com`. Send the requests with cURL or in your application’s language.
  </CodeGroupItem>

  ```python Python
  # Needs httpx and authlib
  import os
  import secrets
  from pathlib import Path
  from urllib.parse import urlencode

  import httpx
  from authlib.oauth2.rfc7636 import create_s256_code_challenge

  AUTH = "https://auth.claude.com"
  # Copy from platform.claude.com after you register your OAuth app.
  CLIENT_ID = "clid_01ABcDeFgHiJkLmNoPqRsTuV"
  REDIRECT_URI = "https://app.example.com/claude/callback"
  JWT_BEARER = "urn:ietf:params:oauth:client-assertion-type:jwt-bearer"


  # Client assertion for auth.claude.com: a JWT from your identity provider,
  # read fresh on every call because the file rotates. Its aud must be the
  # expected audience on the app's Client authentication tab.
  def client_assertion() -> str:
      return Path(os.environ["CLIENT_ASSERTION_FILE"]).read_text().strip()
  ```

  ```typescript TypeScript
  import { createHash, randomBytes, timingSafeEqual } from "node:crypto";
  import { readFile } from "node:fs/promises";

  const AUTH = "https://auth.claude.com";
  // Copy from platform.claude.com after you register your OAuth app.
  const CLIENT_ID = "clid_01ABcDeFgHiJkLmNoPqRsTuV";
  const REDIRECT_URI = "https://app.example.com/claude/callback";
  const JWT_BEARER = "urn:ietf:params:oauth:client-assertion-type:jwt-bearer";

  // Client assertion for auth.claude.com: a JWT from your identity provider,
  // read fresh on every call because the file rotates. Its aud must be the
  // expected audience on the app's Client authentication tab.
  async function clientAssertion() {
    const jwt = await readFile(process.env.CLIENT_ASSERTION_FILE!, "utf8");
    return jwt.trim();
  }

  async function postJson(path: string, body: Record<string, string>) {
    const response = await fetch(`${AUTH}${path}`, {
      method: "POST",
      redirect: "error",
      signal: AbortSignal.timeout(10_000),
      headers: { "content-type": "application/json" },
      body: JSON.stringify(body)
    });
    if (!response.ok) {
      throw new Error(`Request failed: ${response.status} ${await response.text()}`);
    }
    return (await response.json()) as Record<string, unknown>;
  }
  ```

  ```csharp C#
  using System.Buffers.Text;
  using System.Net.Http.Json;
  using System.Security.Cryptography;
  using System.Text;
  using System.Text.Json;

  const string Auth = "https://auth.claude.com";
  // Copy from platform.claude.com after you register your OAuth app.
  const string ClientId = "clid_01ABcDeFgHiJkLmNoPqRsTuV";
  const string RedirectUri = "https://app.example.com/claude/callback";
  const string JwtBearer = "urn:ietf:params:oauth:client-assertion-type:jwt-bearer";
  // Never send the client assertion on to another address
  using var http = new HttpClient(new HttpClientHandler { AllowAutoRedirect = false })
  {
      Timeout = TimeSpan.FromSeconds(10),
  };

  // Client assertion for auth.claude.com: a JWT from your identity provider,
  // read fresh on every call because the file rotates. Its aud must be the
  // expected audience on the app's Client authentication tab.
  async Task<string> ClientAssertion()
  {
      var file = Environment.GetEnvironmentVariable("CLIENT_ASSERTION_FILE")!;
      return (await File.ReadAllTextAsync(file)).Trim();
  }

  string RandomValue(int size) => Base64Url.EncodeToString(RandomNumberGenerator.GetBytes(size));

  string CodeChallenge(string codeVerifier) =>
      Base64Url.EncodeToString(SHA256.HashData(Encoding.ASCII.GetBytes(codeVerifier)));

  string AuthorizeEndpoint(Dictionary<string, string> query)
  {
      var pairs = query.Select(pair => $"{pair.Key}={Uri.EscapeDataString(pair.Value)}");
      return $"{Auth}/oauth/authorize?{string.Join("&", pairs)}";
  }

  async Task<JsonElement> PostJson(string path, Dictionary<string, string> body)
  {
      using var response = await http.PostAsJsonAsync($"{Auth}{path}", body);
      if (!response.IsSuccessStatusCode)
      {
          var details = await response.Content.ReadAsStringAsync();
          throw new HttpRequestException($"Request failed: {(int)response.StatusCode} {details}");
      }
      return await response.Content.ReadFromJsonAsync<JsonElement>();
  }
  ```

  ```go Go
  import (
  	"bytes"
  	"crypto/rand"
  	"crypto/sha256"
  	"crypto/subtle"
  	"encoding/base64"
  	"encoding/json"
  	"errors"
  	"fmt"
  	"io"
  	"net/http"
  	"net/url"
  	"os"
  	"strings"
  	"time"
  )

  const (
  	auth = "https://auth.claude.com"
  	// Copy from platform.claude.com after you register your OAuth app.
  	clientID    = "clid_01ABcDeFgHiJkLmNoPqRsTuV"
  	redirectURI = "https://app.example.com/claude/callback"
  	jwtBearer   = "urn:ietf:params:oauth:client-assertion-type:jwt-bearer"
  )

  var httpClient = &http.Client{
  	Timeout: 10 * time.Second,
  	// A new connection for each request, so a dropped one can't fail later sign-ins
  	Transport: &http.Transport{Proxy: http.ProxyFromEnvironment, DisableKeepAlives: true},
  	// Never send the client assertion on to another address
  	CheckRedirect: func(*http.Request, []*http.Request) error { return http.ErrUseLastResponse },
  }

  // The values of one sign-in
  type signIn struct{ State, Nonce, CodeVerifier, AuthorizeURL, RequestURI string }

  // Client assertion for auth.claude.com: a JWT from your identity provider,
  // read fresh on every call because the file rotates. Its aud must be the
  // expected audience on the app's Client authentication tab.
  func clientAssertion() (string, error) {
  	jwt, err := os.ReadFile(os.Getenv("CLIENT_ASSERTION_FILE"))
  	return strings.TrimSpace(string(jwt)), err
  }

  func codeChallenge(codeVerifier string) string {
  	digest := sha256.Sum256([]byte(codeVerifier))
  	return base64.RawURLEncoding.EncodeToString(digest[:])
  }

  func postJSON(path string, body map[string]string, result any) error {
  	payload, err := json.Marshal(body)
  	if err != nil {
  		return err
  	}
  	response, err := httpClient.Post(auth+path, "application/json", bytes.NewReader(payload))
  	if err != nil {
  		return err
  	}
  	defer response.Body.Close()
  	if response.StatusCode/100 != 2 {
  		details, _ := io.ReadAll(response.Body)
  		return fmt.Errorf("request failed: %d %s", response.StatusCode, details)
  	}
  	return json.NewDecoder(response.Body).Decode(result)
  }
  ```

  ```java Java
  import module java.base;
  import module java.net.http;
  import com.fasterxml.jackson.databind.JsonNode;
  import com.fasterxml.jackson.databind.ObjectMapper; // Jackson comes with the Anthropic SDK

  static final String AUTH = "https://auth.claude.com";
  // Copy from platform.claude.com after you register your OAuth app.
  static final String CLIENT_ID = "clid_01ABcDeFgHiJkLmNoPqRsTuV";
  static final String REDIRECT_URI = "https://app.example.com/claude/callback";
  static final String JWT_BEARER = "urn:ietf:params:oauth:client-assertion-type:jwt-bearer";
  static final Base64.Encoder BASE64_URL = Base64.getUrlEncoder().withoutPadding();
  final ObjectMapper mapper = new ObjectMapper();

  // Client assertion for auth.claude.com: a JWT from your identity provider,
  // read fresh on every call because the file rotates. Its aud must be the
  // expected audience on the app's Client authentication tab.
  String clientAssertion() throws IOException {
      return Files.readString(Path.of(System.getenv("CLIENT_ASSERTION_FILE"))).strip();
  }

  String randomValue(int size) {
      var bytes = new byte[size];
      new SecureRandom().nextBytes(bytes);
      return BASE64_URL.encodeToString(bytes);
  }

  String codeChallenge(String codeVerifier) throws NoSuchAlgorithmException {
      var digest = MessageDigest.getInstance("SHA-256")
          .digest(codeVerifier.getBytes(StandardCharsets.US_ASCII));
      return BASE64_URL.encodeToString(digest);
  }

  String authorizeEndpoint(Map<String, String> query) {
      return query.entrySet().stream()
          .map(pair -> pair.getKey() + "="
              + URLEncoder.encode(pair.getValue(), StandardCharsets.UTF_8))
          .collect(Collectors.joining("&", AUTH + "/oauth/authorize?", ""));
  }

  JsonNode postJson(String path, Map<String, String> body) throws Exception {
      var request = HttpRequest.newBuilder(URI.create(AUTH + path))
          .header("content-type", "application/json")
          .POST(HttpRequest.BodyPublishers.ofString(mapper.writeValueAsString(body)))
          .build();
      // A new connection for each request, so a dropped one can't fail later sign-ins
      var http = HttpClient.newHttpClient();
      try {
          var response = http.sendAsync(request, HttpResponse.BodyHandlers.ofString())
              .get(10, TimeUnit.SECONDS); // the limit covers the response body too
          if (response.statusCode() / 100 != 2) {
              throw new IOException("Request failed: " + response.statusCode() + " " + response.body());
          }
          return mapper.readTree(response.body());
      } finally {
          http.shutdownNow();
      }
  }
  ```

  ```php PHP
  const AUTH = 'https://auth.claude.com';
  // Copy from platform.claude.com after you register your OAuth app.
  const CLIENT_ID = 'clid_01ABcDeFgHiJkLmNoPqRsTuV';
  const REDIRECT_URI = 'https://app.example.com/claude/callback';
  const JWT_BEARER = 'urn:ietf:params:oauth:client-assertion-type:jwt-bearer';

  // Client assertion for auth.claude.com: a JWT from your identity provider,
  // read fresh on every call because the file rotates. Its aud must be the
  // expected audience on the app's Client authentication tab.
  function clientAssertion(): string
  {
      $jwt = file_get_contents((string) getenv('CLIENT_ASSERTION_FILE'))
          ?: throw new \RuntimeException('Cannot read the client assertion file');

      return trim($jwt);
  }

  function base64Url(string $bytes): string
  {
      return rtrim(strtr(base64_encode($bytes), '+/', '-_'), '=');
  }

  /** @param array<string, string> $body */
  function postJson(string $path, array $body): mixed
  {
      $context = stream_context_create(['http' => [
          'method' => 'POST',
          'header' => 'content-type: application/json',
          'content' => json_encode($body, JSON_THROW_ON_ERROR),
          'timeout' => 10,
          'follow_location' => 0, // never send the client assertion on to another address
          'ignore_errors' => true, // keep the body of an error response
      ]]);
      $response = file_get_contents(AUTH . $path, context: $context);
      $status = http_get_last_response_headers()[0] ?? '';
      if ($response === false || !preg_match('{^HTTP/\S+ 2}', $status)) {
          throw new \RuntimeException("Request failed: {$status} {$response}");
      }

      return json_decode($response, associative: true, flags: JSON_THROW_ON_ERROR);
  }
  ```

  ```ruby Ruby
  require "digest"
  require "json"
  require "net/http"
  require "openssl"
  require "securerandom"

  AUTH = "https://auth.claude.com"
  # Copy from platform.claude.com after you register your OAuth app.
  CLIENT_ID = "clid_01ABcDeFgHiJkLmNoPqRsTuV"
  REDIRECT_URI = "https://app.example.com/claude/callback"
  JWT_BEARER = "urn:ietf:params:oauth:client-assertion-type:jwt-bearer"

  # Client assertion for auth.claude.com: a JWT from your identity provider,
  # read fresh on every call because the file rotates. Its aud must be the
  # expected audience on the app's Client authentication tab.
  def client_assertion
    File.read(ENV.fetch("CLIENT_ASSERTION_FILE")).strip
  end

  def code_challenge(code_verifier)
    Digest::SHA256.base64digest(code_verifier).tr("+/", "-_").delete("=")
  end

  def post_json(path, body)
    uri = URI("#{AUTH}#{path}")
    response = Net::HTTP.start(uri.host, uri.port, use_ssl: true, read_timeout: 10) do |http|
      http.post(uri.path, body.to_json, "content-type" => "application/json")
    end
    unless response.is_a?(Net::HTTPSuccess)
      raise "Request failed: #{response.code} #{response.body}"
    end

    JSON.parse(response.body)
  end
  ```
</CodeGroup>

## Step 1: Send your user to Claude to sign in

<Warning>
  If an app waits for the sign-in’s result, such as a desktop, mobile, or CLI app, [complete the sign-in on the device that runs it](https://platform.claude.com/docs/en/manage-claude/oauth-apps/sign-in-with-claude-flow#if-an-app-starts-the-sign-in). Otherwise, someone else can be signed in as your user.
</Warning>

When your user clicks your [Claude sign-in button](https://platform.claude.com/docs/en/manage-claude/oauth-apps/buttons#sign-in-with-claude), redirect their browser to the authorization endpoint, `https://auth.claude.com/oauth/authorize`. There, they sign in to Claude and approve your app.

First, your back end creates three new random values for this sign-in and stores them with the user’s browser session:

* `state`, which you check in Step 2.
* `nonce`, which you check in Step 4.
* A Proof Key for Code Exchange (PKCE) code verifier. You send its `S256` hash (the code challenge) now and the verifier in Step 3. PKCE with `S256` is required.

The cookie that ties these values to the browser must arrive on the redirect from `auth.claude.com`, so it needs `SameSite=Lax`. It can be a cookie of its own, so your main session cookie can stay `Strict`.

The examples ask for the scopes `openid email`: the user’s identity and email address. The approval page lists **Confirm your identity** and **Share your email address**. To get the user’s name as well, add `profile`. For these scopes, the approval page [doesn’t ask for an organization](https://platform.claude.com/docs/en/manage-claude/oauth-apps/sign-in-with-claude-scopes-tokens-and-claims#scopes).

Put your client ID, redirect URI, scopes, `state`, `nonce`, and code challenge in the authorization URL’s query string, with `response_type=code` and `code_challenge_method=S256`. The code verifier stays out of it:

<CodeGroup exclude="shell:cURL, shell:CLI">
  <CodeGroupItem language="cURL">
    Build this URL with your application’s code.
  </CodeGroupItem>

  <CodeGroupItem language="CLI">
    Build this URL with your application’s code.
  </CodeGroupItem>

  ```python Python
  def authorization_request() -> dict:
      state = secrets.token_urlsafe(32)
      nonce = secrets.token_urlsafe(32)
      code_verifier = secrets.token_urlsafe(64)
      code_challenge = create_s256_code_challenge(code_verifier)

      query = urlencode(
          {
              "response_type": "code",
              "client_id": CLIENT_ID,
              "redirect_uri": REDIRECT_URI,
              "scope": "openid email",
              "state": state,
              "nonce": nonce,
              "code_challenge": code_challenge,
              "code_challenge_method": "S256",
          }
      )

      return {
          "state": state,
          "nonce": nonce,
          "code_verifier": code_verifier,
          "authorize_url": f"{AUTH}/oauth/authorize?{query}",
      }


  request = authorization_request()  # on each click, store it in the user's session
  redirect_to = request["authorize_url"]  # answer the click with a 302 to this URL
  ```

  ```typescript TypeScript
  // Call this on each click, and store the result in the user's session.
  function authorizationRequest() {
    const state = randomBytes(32).toString("base64url");
    const nonce = randomBytes(32).toString("base64url");
    const codeVerifier = randomBytes(64).toString("base64url");

    const query = new URLSearchParams({
      response_type: "code",
      client_id: CLIENT_ID,
      redirect_uri: REDIRECT_URI,
      scope: "openid email",
      state,
      nonce,
      code_challenge: createHash("sha256").update(codeVerifier).digest("base64url"),
      code_challenge_method: "S256"
    });

    // Answer the click with a 302 to authorizeUrl
    return { state, nonce, codeVerifier, authorizeUrl: `${AUTH}/oauth/authorize?${query}` };
  }
  ```

  ```csharp C#
  // Call this on each click, and store the result in the user's session.
  Dictionary<string, string> AuthorizationRequest()
  {
      var state = RandomValue(32);
      var nonce = RandomValue(32);
      var codeVerifier = RandomValue(64);

      var authorizeUrl = AuthorizeEndpoint(
          new()
          {
              ["response_type"] = "code",
              ["client_id"] = ClientId,
              ["redirect_uri"] = RedirectUri,
              ["scope"] = "openid email",
              ["state"] = state,
              ["nonce"] = nonce,
              ["code_challenge"] = CodeChallenge(codeVerifier),
              ["code_challenge_method"] = "S256",
          }
      );

      return new()
      {
          ["state"] = state,
          ["nonce"] = nonce,
          ["code_verifier"] = codeVerifier,
          ["authorize_url"] = authorizeUrl, // answer the click with a 302 to this URL
      };
  }
  ```

  ```go Go
  // Call this on each click, and store the result in the user's session.
  func authorizationRequest() signIn {
  	state := rand.Text()
  	nonce := rand.Text()
  	codeVerifier := rand.Text() + rand.Text() // PKCE needs at least 43 characters

  	query := url.Values{
  		"response_type":         {"code"},
  		"client_id":             {clientID},
  		"redirect_uri":          {redirectURI},
  		"scope":                 {"openid email"},
  		"state":                 {state},
  		"nonce":                 {nonce},
  		"code_challenge":        {codeChallenge(codeVerifier)},
  		"code_challenge_method": {"S256"},
  	}

  	return signIn{
  		State:        state,
  		Nonce:        nonce,
  		CodeVerifier: codeVerifier,
  		// Answer the click with a 302 to this URL
  		AuthorizeURL: auth + "/oauth/authorize?" + query.Encode(),
  	}
  }
  ```

  ```java Java
  // Call this on each click, and store the result in the user's session.
  Map<String, String> authorizationRequest() throws Exception {
      var state = randomValue(32);
      var nonce = randomValue(32);
      var codeVerifier = randomValue(64);

      var authorizeUrl = authorizeEndpoint(Map.of(
          "response_type", "code",
          "client_id", CLIENT_ID,
          "redirect_uri", REDIRECT_URI,
          "scope", "openid email",
          "state", state,
          "nonce", nonce,
          "code_challenge", codeChallenge(codeVerifier),
          "code_challenge_method", "S256"));

      return Map.of(
          "state", state,
          "nonce", nonce,
          "code_verifier", codeVerifier,
          "authorize_url", authorizeUrl); // answer the click with a 302 to this URL
  }
  ```

  ```php PHP
  /**
   * Call this on each click, and store the result in the user's session.
   *
   * @return array<string, string>
   */
  function authorizationRequest(): array
  {
      $state = base64Url(random_bytes(32));
      $nonce = base64Url(random_bytes(32));
      $codeVerifier = base64Url(random_bytes(64));

      $query = http_build_query([
          'response_type' => 'code',
          'client_id' => CLIENT_ID,
          'redirect_uri' => REDIRECT_URI,
          'scope' => 'openid email',
          'state' => $state,
          'nonce' => $nonce,
          'code_challenge' => base64Url(hash('sha256', $codeVerifier, binary: true)),
          'code_challenge_method' => 'S256',
      ]);

      return [
          'state' => $state,
          'nonce' => $nonce,
          'code_verifier' => $codeVerifier,
          // Answer the click with a 302 to this URL
          'authorize_url' => AUTH . "/oauth/authorize?{$query}",
      ];
  }
  ```

  ```ruby Ruby
  # Call this on each click, and store the result in the user's session.
  def authorization_request
    state = SecureRandom.urlsafe_base64(32)
    nonce = SecureRandom.urlsafe_base64(32)
    code_verifier = SecureRandom.urlsafe_base64(64)

    query = URI.encode_www_form(
      response_type: "code",
      client_id: CLIENT_ID,
      redirect_uri: REDIRECT_URI,
      scope: "openid email",
      state:,
      nonce:,
      code_challenge: code_challenge(code_verifier),
      code_challenge_method: "S256"
    )

    # Answer the click with a 302 to authorize_url
    {
      "state" => state,
      "nonce" => nonce,
      "code_verifier" => code_verifier,
      "authorize_url" => "#{AUTH}/oauth/authorize?#{query}"
    }
  end
  ```
</CodeGroup>

Three more cases change this step:

* **You want the URL’s values out of the browser:** [Send a pushed authorization request](https://platform.claude.com/docs/en/manage-claude/oauth-apps/sign-in-with-claude-flow#pushed-authorization-request). It adds a request from your back end.
* **You need a new ID token later:** [Ask for a refresh token](https://platform.claude.com/docs/en/manage-claude/oauth-apps/sign-in-with-claude-flow#refresh-token).
* **The user is already logged in to your product and is adding Claude as a login:** [Start from a form](https://platform.claude.com/docs/en/manage-claude/oauth-apps/sign-in-with-claude-flow#add-claude-to-an-account), not a link.

## Step 2: Check the callback

After your user approves, `auth.claude.com` redirects their browser to your redirect URI with a one-time code:

```text wrap
https://app.example.com/claude/callback?code=AUTH_CODE&iss=https%3A%2F%2Fidentity.anthropic.com%2Fusers&state=RANDOM_STATE
```

If your user declines, the redirect carries an error instead of a code:

```text wrap
https://app.example.com/claude/callback?error=access_denied&error_description=the+user+declined+the+request&iss=https%3A%2F%2Fidentity.anthropic.com%2Fusers&state=RANDOM_STATE
```

Check every callback. If `state` or `iss` is missing or doesn’t match, stop. Redirect to an error page so that the code isn’t left in the address bar. To confirm that the callback answers your request, make these checks in order:

1. **Check `state`.** It must match the value you stored in Step 1. Read that value from this browser’s own session. If you look it up by the callback’s `state`, a forwarded link can sign your user in as someone else.
2. **Check `iss`.** It names the sign-in’s issuer. After URL decoding, it must be exactly `https://identity.anthropic.com/users`, even though the redirect comes from `auth.claude.com`.
3. **Check for `error`.** If it’s present, stop and tell your user that the sign-in didn’t complete. Don’t assume that they declined, because you also get `access_denied` when they [can’t approve the request](https://platform.claude.com/docs/en/manage-claude/oauth-apps/sign-in-with-claude-scopes-tokens-and-claims#errors).

If the checks pass and there is a `code`, do Step 3 right away: the code is single-use and expires after 5 minutes.

## Step 3: Exchange the code for an ID token

Send the code, the code verifier, and your client assertion to the token endpoint, `https://auth.claude.com/v1/oauth/token`. The ID token never passes through the browser.

An authentication library might skip security checks if you replace its token request with this one. First, see [If you use an authentication library](https://platform.claude.com/docs/en/manage-claude/oauth-apps/sign-in-with-claude-flow#authentication-library).

This example uses the callback’s query parameters and the values you stored in Step 1:

<CodeGroup exclude="shell:CLI">
  ```bash cURL
  # Send this only after you check the callback's state, iss, and error
  curl https://auth.claude.com/v1/oauth/token \
    -H "content-type: application/json" \
    -d @- <<'JSON'
  {
    "grant_type": "authorization_code",
    "code": "AUTH_CODE",
    "code_verifier": "ORIGINAL_CODE_VERIFIER",
    "redirect_uri": "https://app.example.com/claude/callback",
    "client_id": "clid_01ABcDeFgHiJkLmNoPqRsTuV",
    "client_assertion_type": "urn:ietf:params:oauth:client-assertion-type:jwt-bearer",
    "client_assertion": "YOUR_CLIENT_ASSERTION_JWT"
  }
  JSON
  ```

  <CodeGroupItem language="CLI">
    The `ant` CLI has no command for `auth.claude.com`. Send the request with cURL or in your application’s language.
  </CodeGroupItem>

  ```python Python
  def handle_callback(stored: dict, params: dict) -> str:
      if not secrets.compare_digest(
          params.get("state", "").encode(), stored["state"].encode()
      ):
          raise ValueError("state does not match")  # redirect to your error page
      if params.get("iss") != "https://identity.anthropic.com/users":
          raise ValueError("iss does not match")  # redirect to your error page
      if "error" in params:  # for example access_denied
          raise PermissionError(params["error"])
      code = params["code"]  # single-use, expires after 5 minutes
      response = httpx.post(
          f"{AUTH}/v1/oauth/token",
          json={
              "grant_type": "authorization_code",
              "code": code,
              "code_verifier": stored["code_verifier"],
              "redirect_uri": REDIRECT_URI,
              "client_id": CLIENT_ID,
              "client_assertion_type": JWT_BEARER,
              "client_assertion": client_assertion(),
          },
      )
      response.raise_for_status()
      # Validate the ID token before you use its claims
      return response.json()["id_token"]
  ```

  ```typescript TypeScript
  async function handleCallback(
    stored: { state: string; codeVerifier: string },
    params: URLSearchParams
  ) {
    const received = new TextEncoder().encode(params.get("state") ?? "");
    const expected = new TextEncoder().encode(stored.state);
    if (
      !stored.state ||
      received.length !== expected.length ||
      !timingSafeEqual(received, expected)
    ) {
      throw new Error("state does not match"); // redirect to your error page
    }
    if (params.get("iss") !== "https://identity.anthropic.com/users") {
      throw new Error("iss does not match"); // redirect to your error page
    }
    if (params.has("error")) {
      throw new Error(`Sign-in failed: ${params.get("error")}`); // for example access_denied
    }
    const code = params.get("code"); // single-use, expires after 5 minutes
    if (!code) {
      throw new Error("code is missing");
    }

    const response = await postJson("/v1/oauth/token", {
      grant_type: "authorization_code",
      code,
      code_verifier: stored.codeVerifier,
      redirect_uri: REDIRECT_URI,
      client_id: CLIENT_ID,
      client_assertion_type: JWT_BEARER,
      client_assertion: await clientAssertion()
    });
    // Validate the ID token before you use its claims
    return response.id_token as string;
  }
  ```

  ```csharp C#
  async Task<string> HandleCallback(
      Dictionary<string, string> stored,
      Dictionary<string, string> parameters
  )
  {
      var received = Encoding.UTF8.GetBytes(parameters.GetValueOrDefault("state", ""));
      if (!CryptographicOperations.FixedTimeEquals(received, Encoding.UTF8.GetBytes(stored["state"])))
      {
          // Redirect to your error page
          throw new InvalidOperationException("state does not match");
      }
      if (parameters.GetValueOrDefault("iss") != "https://identity.anthropic.com/users")
      {
          // Redirect to your error page
          throw new InvalidOperationException("iss does not match");
      }
      if (parameters.TryGetValue("error", out var error)) // for example access_denied
      {
          throw new InvalidOperationException($"Sign-in failed: {error}");
      }

      var response = await PostJson(
          "/v1/oauth/token",
          new()
          {
              ["grant_type"] = "authorization_code",
              ["code"] = parameters["code"], // single-use, expires after 5 minutes
              ["code_verifier"] = stored["code_verifier"],
              ["redirect_uri"] = RedirectUri,
              ["client_id"] = ClientId,
              ["client_assertion_type"] = JwtBearer,
              ["client_assertion"] = await ClientAssertion(),
          }
      );
      // Validate the ID token before you use its claims
      return response.GetProperty("id_token").GetString()!;
  }
  ```

  ```go Go
  func handleCallback(stored signIn, params url.Values) (string, error) {
  	received := []byte(params.Get("state"))
  	if stored.State == "" || subtle.ConstantTimeCompare(received, []byte(stored.State)) != 1 {
  		return "", errors.New("state does not match") // redirect to your error page
  	}
  	if params.Get("iss") != "https://identity.anthropic.com/users" {
  		return "", errors.New("iss does not match") // redirect to your error page
  	}
  	if params.Has("error") { // for example access_denied
  		return "", fmt.Errorf("sign-in failed: %s", params.Get("error"))
  	}
  	code := params.Get("code") // single-use, expires after 5 minutes
  	if code == "" {
  		return "", errors.New("code is missing")
  	}
  	assertion, err := clientAssertion()
  	if err != nil {
  		return "", err
  	}

  	var result struct {
  		IDToken string `json:"id_token"`
  	}
  	err = postJSON("/v1/oauth/token", map[string]string{
  		"grant_type":            "authorization_code",
  		"code":                  code,
  		"code_verifier":         stored.CodeVerifier,
  		"redirect_uri":          redirectURI,
  		"client_id":             clientID,
  		"client_assertion_type": jwtBearer,
  		"client_assertion":      assertion,
  	}, &result)
  	// Validate the ID token before you use its claims
  	return result.IDToken, err
  }
  ```

  ```java Java
  String handleCallback(Map<String, String> stored, Map<String, String> params) throws Exception {
      var received = params.getOrDefault("state", "").getBytes(StandardCharsets.UTF_8);
      if (!MessageDigest.isEqual(received, stored.get("state").getBytes(StandardCharsets.UTF_8))) {
          throw new IllegalStateException("state does not match"); // redirect to your error page
      }
      if (!"https://identity.anthropic.com/users".equals(params.get("iss"))) {
          throw new IllegalStateException("iss does not match"); // redirect to your error page
      }
      if (params.containsKey("error")) { // for example access_denied
          throw new IllegalStateException("Sign-in failed: " + params.get("error"));
      }

      var response = postJson("/v1/oauth/token", Map.of(
          "grant_type", "authorization_code",
          "code", params.get("code"), // single-use, expires after 5 minutes
          "code_verifier", stored.get("code_verifier"),
          "redirect_uri", REDIRECT_URI,
          "client_id", CLIENT_ID,
          "client_assertion_type", JWT_BEARER,
          "client_assertion", clientAssertion()));
      // Validate the ID token before you use its claims
      return response.get("id_token").asText();
  }
  ```

  ```php PHP
  /**
   * @param array<string, string> $stored
   * @param array<string, mixed> $params
   */
  function handleCallback(array $stored, array $params): string
  {
      $state = $params['state'] ?? null;
      if (!is_string($state) || !hash_equals($stored['state'], $state)) {
          throw new \RuntimeException('state does not match'); // redirect to your error page
      }
      if (($params['iss'] ?? null) !== 'https://identity.anthropic.com/users') {
          throw new \RuntimeException('iss does not match'); // redirect to your error page
      }
      if (isset($params['error'])) { // for example access_denied
          throw new \RuntimeException('Sign-in failed: ' . json_encode($params['error']));
      }
      $code = $params['code'] ?? null; // single-use, expires after 5 minutes
      if (!is_string($code)) {
          throw new \RuntimeException('code is missing');
      }

      /** @var array{id_token: string} $response */
      $response = postJson('/v1/oauth/token', [
          'grant_type' => 'authorization_code',
          'code' => $code,
          'code_verifier' => $stored['code_verifier'],
          'redirect_uri' => REDIRECT_URI,
          'client_id' => CLIENT_ID,
          'client_assertion_type' => JWT_BEARER,
          'client_assertion' => clientAssertion(),
      ]);

      // Validate the ID token before you use its claims
      return $response['id_token'];
  }
  ```

  ```ruby Ruby
  def handle_callback(stored, params)
    unless OpenSSL.secure_compare(params["state"].to_s, stored.fetch("state"))
      raise "state does not match" # redirect to your error page
    end
    unless params["iss"] == "https://identity.anthropic.com/users"
      raise "iss does not match" # redirect to your error page
    end
    raise "Sign-in failed: #{params["error"]}" if params.key?("error") # for example access_denied

    response = post_json("/v1/oauth/token", {
      grant_type: "authorization_code",
      code: params.fetch("code"), # single-use, expires after 5 minutes
      code_verifier: stored.fetch("code_verifier"),
      redirect_uri: REDIRECT_URI,
      client_id: CLIENT_ID,
      client_assertion_type: JWT_BEARER,
      client_assertion:
    })
    # Validate the ID token before you use its claims
    response.fetch("id_token")
  end
  ```
</CodeGroup>

The response holds the ID token. Sign-in doesn’t need `access_token`:

```json
{
  "access_token": "EXAMPLE_ACCESS_TOKEN",
  "token_type": "Bearer",
  "expires_in": 3600,
  "id_token": "EXAMPLE_ID_TOKEN",
  "scope": "openid email"
}
```

## Step 4: Validate the ID token

The ID token is a JWT: a set of facts about your user, called claims, that Anthropic signs. The examples don’t cover this step. Use a JWT library to verify the signature, and give it two things:

* **The keys:** Anthropic’s public keys are at the `jwks_uri` in the [discovery document](https://platform.claude.com/docs/en/manage-claude/oauth-apps/sign-in-with-claude-scopes-tokens-and-claims#discovery-document-values).
* **The signing algorithm:** Allow only the one that your app uses, not every algorithm in the discovery document. That’s ES256 unless you switched your app to RS256.

Then, reject the ID token unless all of the following are true:

* `iss` is `https://identity.anthropic.com/users`.
* `aud` is your client ID.
* `exp` is in the future.
* `nonce` matches the value you stored in Step 1.

Most JWT libraries check the signature and `exp`. Many check `iss` and `aud` only when you pass the expected values, so pass them. Compare `nonce` yourself. For every claim, see [ID token claims](https://platform.claude.com/docs/en/manage-claude/oauth-apps/sign-in-with-claude-scopes-tokens-and-claims#id-token-claims).

If your library rejects the algorithm or you don’t use a library, see [Verify ID token signatures](https://platform.claude.com/docs/en/manage-claude/oauth-apps/sign-in-with-claude-id-token-signatures).

## Step 5: Create or link your user’s account

Look up your user’s account by the ID token’s `sub` claim, not the email address. `sub` stays the same each time a person signs in to one OAuth app. Each app receives a different `sub` for the same person, including your own test and production apps.

If an account has that `sub`, start your own session for your user.

If the `sub` is new, check whether an account already has the [same email address](https://platform.claude.com/docs/en/manage-claude/oauth-apps/sign-in-with-claude-flow#compare-email-addresses) so that your user doesn’t get a second account. This check needs the `email` scope. Then, check the ID token’s [`email_verified` claim](https://platform.claude.com/docs/en/manage-claude/oauth-apps/sign-in-with-claude-scopes-tokens-and-claims#email-verified), which is either `true` or absent:

* **No account has the address:** [Present your privacy policy and your own terms](https://platform.claude.com/docs/en/manage-claude/oauth-apps/sign-in-with-claude-flow#sign-in-data). Then, create an account.
* **An account has the address, and `email_verified` is `true`:** Use that account. Your user doesn’t need to log in to it.
* **An account has the address, and `email_verified` is absent:** Require your user to log in to that account once to prove that it’s theirs, even if the browser is already logged in to it. If they log in to another account, don’t link it.

<Warning>
  Don’t store the `sub` on an account only because the browser is logged in to it. First, see [If a logged-in user adds Claude to their account](https://platform.claude.com/docs/en/manage-claude/oauth-apps/sign-in-with-claude-flow#add-claude-to-an-account).
</Warning>

Store the `sub` on the new or existing account. Then, start your own session for your user.

### Compare email addresses

Look up accounts by the ID token’s `email` claim, ignoring case. Your database might also match addresses that aren’t the same, which could let your user into another person’s account. Compare each returned address with the claim in your code:

1. Lowercase only the letters A to Z in both addresses. Don’t use a built-in case function, which might also change other letters.
2. Check that the whole addresses are identical. Don’t remove dots or anything after a `+`.

If the addresses differ, that account doesn’t have your user’s address. Leave it unchanged.

Don’t upsert on the address or let an authentication library link accounts by email address unless it follows every rule in this step.

## Plan for lost access to Claude

Give every account another way to log in. Some people in Claude Enterprise organizations [can’t sign in with Claude](https://platform.claude.com/docs/en/manage-claude/oauth-apps/sign-in-with-claude-scopes-tokens-and-claims#errors), even if they signed up that way earlier.

Anthropic doesn’t notify your app when your user deletes their Claude account. After that, they can no longer sign in with Claude. You decide what to do with their account in your product.

## Follow the terms for Sign-In Data

Under Section 2 of the [Linked Identity Terms](https://www.anthropic.com/legal/linked-identity-terms), you must maintain a privacy policy that covers Sign-In Data, such as name and email address. Present that policy and your own terms to your user before creating an account for them. You must delete Sign-In Data within 30 days after their account with you closes or at their request, unless law requires you to keep it.

## Special cases

### If an app waits for the sign-in’s result

Don’t receive the callback on your back end and send the result to the waiting app, such as by polling. A matching `state` doesn’t show who approved. Anyone can start a sign-in, send its link to someone else, and be signed in as them once they approve.

Instead, complete the sign-in on the device that started it:

1. Do Step 1 in the app. Create and store `state`, `nonce`, and the code verifier there, and open the authorization URL in a browser. For a confidential client, put the values in the URL because the app doesn’t hold the client assertion that a [pushed authorization request](https://platform.claude.com/docs/en/manage-claude/oauth-apps/sign-in-with-claude-flow#pushed-authorization-request) needs.
2. Receive the callback in the app, and check `state` and `iss` there.
3. Do Steps 3 to 5 where your client type allows.

The kind of app determines the redirect URI:

* **Desktop or CLI app:** It can use a [local redirect URI](https://platform.claude.com/docs/en/manage-claude/oauth-apps/sign-in-with-claude-scopes-tokens-and-claims#local-redirect-uris).
* **Mobile app:** It can use its own HTTPS redirect URI that opens the app. If that URI opens in a browser instead, have the server at that URI discard the code and redirect to an error page.

The client type determines where Steps 3 to 5 run:

* **Public client:** Do them in the app.
* **Confidential client:** Send the code, code verifier, `nonce`, and redirect URI to your back end for those steps. Return your session in the response body, not as a cookie.

If the app opens your own login page instead, that page must act as the app’s OAuth server, as [RFC 8252](https://www.rfc-editor.org/rfc/rfc8252) describes:

1. The app sends its own `state` and code challenge.
2. Your page passes the app only a single-use code, and only by redirecting to a registered URI that the app receives on the device. Match that URI exactly, except for a local URI’s port. If an HTTPS URI opens in a browser instead, have its server discard the code and redirect to an error page.
3. The app checks `state` on return and redeems the code with its verifier.

These rules apply to both routes:

* Never let anyone paste the callback’s URL, or a code from the callback, into the app.
* If the callback can’t reach the device that started the sign-in, as with a chatbot, don’t start sign-ins there.
* Don’t start sign-ins on a page that identifies a chatbot’s or app’s user from something a person can forward. Examples are a token in the page’s URL and a code from the chatbot or app.
* For a CLI over SSH, have the user forward the local redirect URI’s port.

### If a logged-in user adds Claude to their account

Someone can trick your user’s browser into logging in to the wrong account, such as with an emailed sign-in link. If you then link Claude to that account, your user’s later sign-ins go there. To let a logged-in user add Claude as a way to log in, change the steps as follows:

1. Start Step 1 from a `POST` form, not a plain link. Cover the form with your cross-site request forgery (CSRF) protection. Use a token tied to the session.
2. Show the account’s verified email address on the form so that the user sees which account it is. Don’t let other sites show the form in a frame.
3. Put the account’s ID in the form. When the form arrives, continue only if that ID matches the account that’s logged in to this browser’s session. Store the session’s account ID on your server with `state`, `nonce`, and the code verifier.
4. Redirect from the form with status 302 or 303 because a 307 sends the form’s contents on. If your Content Security Policy has a `form-action` directive, add `https://auth.claude.com` to it.
5. Before Step 3, check that the stored account is still the one logged in to this browser’s session. If it isn’t, or if no one is logged in, redirect to an error page and don’t exchange the code.
6. In Step 5, skip the email lookup and store the `sub` on that account. If another account already has that `sub`, show an error instead.
7. After you link the account or show an error, delete the values that you stored in item 3 so that nobody can reuse them.

### If you use an authentication library

If you replace the library’s token request with your own, the library might skip the checks in Steps 2 and 4, including the signature. NextAuth.js v4 does. In that case, make the checks yourself. Before you let a library link accounts, see [Compare email addresses](https://platform.claude.com/docs/en/manage-claude/oauth-apps/sign-in-with-claude-flow#compare-email-addresses).

### If you want to keep the values out of the browser

With a pushed authorization request (PAR), your back end sends the values to `auth.claude.com` with its client assertion and receives a short-lived `request_uri`. The browser then carries only your client ID and the `request_uri`. A [public client](https://platform.claude.com/docs/en/manage-claude/oauth-apps/sign-in-with-claude-scopes-tokens-and-claims#public-clients) leaves out the client assertion.

<CodeGroup exclude="shell:CLI">
  ```bash cURL
  curl https://auth.claude.com/v1/oauth/par \
    -H "content-type: application/json" \
    -d @- <<'JSON'
  {
    "response_type": "code",
    "client_id": "clid_01ABcDeFgHiJkLmNoPqRsTuV",
    "redirect_uri": "https://app.example.com/claude/callback",
    "scope": "openid email",
    "state": "RANDOM_STATE",
    "nonce": "RANDOM_NONCE",
    "code_challenge": "BASE64URL_SHA256_OF_VERIFIER",
    "code_challenge_method": "S256",
    "client_assertion_type": "urn:ietf:params:oauth:client-assertion-type:jwt-bearer",
    "client_assertion": "YOUR_CLIENT_ASSERTION_JWT"
  }
  JSON
  ```

  <CodeGroupItem language="CLI">
    The `ant` CLI has no command for `auth.claude.com`. Send the request with cURL or in your application’s language.
  </CodeGroupItem>

  ```python Python
  def push_authorization_request() -> dict:
      state = secrets.token_urlsafe(32)
      nonce = secrets.token_urlsafe(32)
      code_verifier = secrets.token_urlsafe(64)
      code_challenge = create_s256_code_challenge(code_verifier)

      response = httpx.post(
          f"{AUTH}/v1/oauth/par",
          json={
              "response_type": "code",
              "client_id": CLIENT_ID,
              "redirect_uri": REDIRECT_URI,
              "scope": "openid email",
              "state": state,
              "nonce": nonce,
              "code_challenge": code_challenge,
              "code_challenge_method": "S256",
              "client_assertion_type": JWT_BEARER,
              "client_assertion": client_assertion(),
          },
      )
      response.raise_for_status()  # on an error, do not redirect the browser

      return {
          "state": state,
          "nonce": nonce,
          "code_verifier": code_verifier,
          "request_uri": response.json()["request_uri"],  # valid for 600 seconds
      }


  par = push_authorization_request()  # on each click, store it in the user's session
  ```

  ```typescript TypeScript
  // Call this on each click, and store the result in the user's session.
  async function pushAuthorizationRequest() {
    const state = randomBytes(32).toString("base64url");
    const nonce = randomBytes(32).toString("base64url");
    const codeVerifier = randomBytes(64).toString("base64url");

    // On an error, do not redirect the browser
    const response = await postJson("/v1/oauth/par", {
      response_type: "code",
      client_id: CLIENT_ID,
      redirect_uri: REDIRECT_URI,
      scope: "openid email",
      state,
      nonce,
      code_challenge: createHash("sha256").update(codeVerifier).digest("base64url"),
      code_challenge_method: "S256",
      client_assertion_type: JWT_BEARER,
      client_assertion: await clientAssertion()
    });

    // The request URI is valid for 600 seconds
    return { state, nonce, codeVerifier, requestUri: response.request_uri as string };
  }
  ```

  ```csharp C#
  // Call this on each click, and store the result in the user's session.
  async Task<Dictionary<string, string>> PushAuthorizationRequest()
  {
      var state = RandomValue(32);
      var nonce = RandomValue(32);
      var codeVerifier = RandomValue(64);

      // On an error, do not redirect the browser
      var response = await PostJson(
          "/v1/oauth/par",
          new()
          {
              ["response_type"] = "code",
              ["client_id"] = ClientId,
              ["redirect_uri"] = RedirectUri,
              ["scope"] = "openid email",
              ["state"] = state,
              ["nonce"] = nonce,
              ["code_challenge"] = CodeChallenge(codeVerifier),
              ["code_challenge_method"] = "S256",
              ["client_assertion_type"] = JwtBearer,
              ["client_assertion"] = await ClientAssertion(),
          }
      );

      return new()
      {
          ["state"] = state,
          ["nonce"] = nonce,
          ["code_verifier"] = codeVerifier,
          ["request_uri"] = response.GetProperty("request_uri").GetString()!, // valid for 600 seconds
      };
  }
  ```

  ```go Go
  // Call this on each click, and store the result in the user's session.
  func pushAuthorizationRequest() (signIn, error) {
  	state := rand.Text()
  	nonce := rand.Text()
  	codeVerifier := rand.Text() + rand.Text() // PKCE needs at least 43 characters
  	assertion, err := clientAssertion()
  	if err != nil {
  		return signIn{}, err
  	}

  	var result struct {
  		RequestURI string `json:"request_uri"` // valid for 600 seconds
  	}
  	err = postJSON("/v1/oauth/par", map[string]string{
  		"response_type":         "code",
  		"client_id":             clientID,
  		"redirect_uri":          redirectURI,
  		"scope":                 "openid email",
  		"state":                 state,
  		"nonce":                 nonce,
  		"code_challenge":        codeChallenge(codeVerifier),
  		"code_challenge_method": "S256",
  		"client_assertion_type": jwtBearer,
  		"client_assertion":      assertion,
  	}, &result)
  	if err != nil {
  		return signIn{}, err // do not redirect the browser
  	}

  	return signIn{
  		State:        state,
  		Nonce:        nonce,
  		CodeVerifier: codeVerifier,
  		RequestURI:   result.RequestURI,
  	}, nil
  }
  ```

  ```java Java
  // Call this on each click, and store the result in the user's session.
  Map<String, String> pushAuthorizationRequest() throws Exception {
      var state = randomValue(32);
      var nonce = randomValue(32);
      var codeVerifier = randomValue(64);

      // On an error, do not redirect the browser
      var response = postJson("/v1/oauth/par", Map.of(
          "response_type", "code",
          "client_id", CLIENT_ID,
          "redirect_uri", REDIRECT_URI,
          "scope", "openid email",
          "state", state,
          "nonce", nonce,
          "code_challenge", codeChallenge(codeVerifier),
          "code_challenge_method", "S256",
          "client_assertion_type", JWT_BEARER,
          "client_assertion", clientAssertion()));

      return Map.of(
          "state", state,
          "nonce", nonce,
          "code_verifier", codeVerifier,
          "request_uri", response.get("request_uri").asText()); // valid for 600 seconds
  }
  ```

  ```php PHP
  /**
   * Call this on each click, and store the result in the user's session.
   *
   * @return array<string, string>
   */
  function pushAuthorizationRequest(): array
  {
      $state = base64Url(random_bytes(32));
      $nonce = base64Url(random_bytes(32));
      $codeVerifier = base64Url(random_bytes(64));

      // On an error, do not redirect the browser
      /** @var array{request_uri: string} $response */
      $response = postJson('/v1/oauth/par', [
          'response_type' => 'code',
          'client_id' => CLIENT_ID,
          'redirect_uri' => REDIRECT_URI,
          'scope' => 'openid email',
          'state' => $state,
          'nonce' => $nonce,
          'code_challenge' => base64Url(hash('sha256', $codeVerifier, binary: true)),
          'code_challenge_method' => 'S256',
          'client_assertion_type' => JWT_BEARER,
          'client_assertion' => clientAssertion(),
      ]);

      return [
          'state' => $state,
          'nonce' => $nonce,
          'code_verifier' => $codeVerifier,
          'request_uri' => $response['request_uri'], // valid for 600 seconds
      ];
  }
  ```

  ```ruby Ruby
  # Call this on each click, and store the result in the user's session.
  def push_authorization_request
    state = SecureRandom.urlsafe_base64(32)
    nonce = SecureRandom.urlsafe_base64(32)
    code_verifier = SecureRandom.urlsafe_base64(64)

    # On an error, do not redirect the browser
    response = post_json("/v1/oauth/par", {
      response_type: "code",
      client_id: CLIENT_ID,
      redirect_uri: REDIRECT_URI,
      scope: "openid email",
      state:,
      nonce:,
      code_challenge: code_challenge(code_verifier),
      code_challenge_method: "S256",
      client_assertion_type: JWT_BEARER,
      client_assertion:
    })

    # The request URI is valid for 600 seconds
    {
      "state" => state,
      "nonce" => nonce,
      "code_verifier" => code_verifier,
      "request_uri" => response.fetch("request_uri")
    }
  end
  ```
</CodeGroup>

`auth.claude.com` responds with HTTP 201:

```json
{
  "request_uri": "urn:ietf:params:oauth:request_uri:EXAMPLE",
  "expires_in": 600
}
```

Redirect the browser with the client ID and the `request_uri`:

<CodeGroup exclude="shell:cURL, shell:CLI">
  <CodeGroupItem language="cURL">
    Build this URL with your application’s code.
  </CodeGroupItem>

  <CodeGroupItem language="CLI">
    Build this URL with your application’s code.
  </CodeGroupItem>

  ```python Python
  def authorize_url(par: dict) -> str:
      query = urlencode({"client_id": CLIENT_ID, "request_uri": par["request_uri"]})
      return f"{AUTH}/oauth/authorize?{query}"


  redirect_to = authorize_url(par)  # answer the click with a 302 to this URL
  ```

  ```typescript TypeScript
  // Answer the click with a 302 to this URL
  function authorizeUrl(par: { requestUri: string }) {
    const query = new URLSearchParams({ client_id: CLIENT_ID, request_uri: par.requestUri });
    return `${AUTH}/oauth/authorize?${query}`;
  }
  ```

  ```csharp C#
  // Answer the click with a 302 to this URL
  string AuthorizeUrl(Dictionary<string, string> par) =>
      AuthorizeEndpoint(new() { ["client_id"] = ClientId, ["request_uri"] = par["request_uri"] });
  ```

  ```go Go
  // Answer the click with a 302 to this URL
  func authorizeURL(par signIn) string {
  	query := url.Values{"client_id": {clientID}, "request_uri": {par.RequestURI}}
  	return auth + "/oauth/authorize?" + query.Encode()
  }
  ```

  ```java Java
  // Answer the click with a 302 to this URL
  String authorizeUrl(Map<String, String> par) {
      return authorizeEndpoint(Map.of("client_id", CLIENT_ID, "request_uri", par.get("request_uri")));
  }
  ```

  ```php PHP
  /**
   * Answer the click with a 302 to this URL.
   *
   * @param array<string, string> $par
   */
  function authorizeUrl(array $par): string
  {
      $query = http_build_query(['client_id' => CLIENT_ID, 'request_uri' => $par['request_uri']]);

      return AUTH . "/oauth/authorize?{$query}";
  }
  ```

  ```ruby Ruby
  # Answer the click with a 302 to this URL
  def authorize_url(par)
    query = URI.encode_www_form(client_id: CLIENT_ID, request_uri: par.fetch("request_uri"))
    "#{AUTH}/oauth/authorize?#{query}"
  end
  ```
</CodeGroup>

Steps 2 to 4 use the `state`, `nonce`, and code verifier that you stored.

### If you need a refresh token

A refresh gives your app a new ID token without sending the user back to Claude. To get a refresh token, follow these steps:

1. On the app’s **Permissions** tab, turn on **Offline access**.
2. In Step 1, add `offline_access` to `scope`. The approval page then asks the user to let your app keep this access without signing in again.
3. In Step 3, keep the `refresh_token` that the response adds. In Step 5, store it with the user’s `sub` in place of any earlier one.

To use it, see [Refresh rules](https://platform.claude.com/docs/en/manage-claude/oauth-apps/sign-in-with-claude-scopes-tokens-and-claims#refresh-rules) and [ID tokens from a refresh](https://platform.claude.com/docs/en/manage-claude/oauth-apps/sign-in-with-claude-scopes-tokens-and-claims#id-tokens-from-a-refresh). The token belongs to a [sign-in connection](https://platform.claude.com/docs/en/manage-claude/oauth-apps/sign-in-with-claude-connections), which you or the user can end.

## Next steps

<CardGroup cols={2}>
  <Card title="Set up and publish your sign-in app" icon="rocket" href="https://platform.claude.com/docs/en/manage-claude/oauth-apps/sign-in-with-claude-setup#manage-test-users">
    Add test users, and then publish the app so that any Claude user can sign in
  </Card>

  <Card title="Let people sign up from your connector" icon="link" href="https://platform.claude.com/docs/en/manage-claude/oauth-apps/sign-in-from-your-connector">
    Run these steps on your connector’s authorization server
  </Card>
</CardGroup>