---
title: Let people sign in with Claude
url: https://platform.claude.com/docs/en/manage-claude/oauth-apps/sign-in-with-claude
description: Let your users sign up for or sign in to your application with Claude, from your connector or your homepage.
---

<Warning>
  Signing in with Claude is a Beta Service: prerelease software provided under your agreement with Anthropic, such as the [Commercial Terms of Service](https://www.anthropic.com/legal/commercial-terms), and the [Service Specific Terms](https://www.anthropic.com/legal/service-specific-terms). Endpoints, parameters, and behavior can change during the beta. It might not be suitable for production use.
</Warning>

Add Claude as a sign-in option so that Claude users can become your users. They sign up or sign in with their Claude account, from your connector in Claude or from your app or website. You receive the name and email address that they approve, never their Claude credentials.

## Why add Claude as a sign-in option

Signing in with Claude helps you do the following:

* **Acquire new users:** People sign up from inside Claude when they add a connector with a [Verified listing](https://claude.com/docs/connectors/verification#list-your-own-connector).
* **Reduce drop-off at sign-up:** New users sign up with their Claude account instead of creating a separate login.
* **Offer one login everywhere:** The same account works from your connector and from your app or website.

To let customers pay for the Claude usage in your product, use [Linked billing](https://platform.claude.com/docs/en/manage-claude/oauth-apps/linked-billing), a separate feature.

## How signing in with Claude works

You register one OAuth app, and both your connector and your product use it. A sign-in works like this:

1. Your user chooses Claude, from your connector or from your login page, and signs in to Claude.
2. Claude’s approval page displays your app’s name and what it asks for: an identifier for the user’s account and, if you request them, their email address and name.
3. The user approves the request, and the browser returns to your server.
4. Your app receives a signed ID token with those details.

For a sign-in that asks only for those details, the user [doesn’t need a Claude organization](https://platform.claude.com/docs/en/manage-claude/oauth-apps/sign-in-with-claude-scopes-tokens-and-claims#scopes) unless the app is limited to your organization. Approving the sign-in doesn’t let your app use Claude on the user’s behalf or bill them.

Signing in with Claude uses [Claude Platform OAuth](https://platform.claude.com/docs/en/manage-claude/oauth-apps/overview). Each sign-in is an OpenID Connect (OIDC) authorization code flow with Proof Key for Code Exchange (PKCE), and Anthropic is the OpenID provider.

<Card title="Set up your sign-in app" icon="settings" href="https://platform.claude.com/docs/en/manage-claude/oauth-apps/sign-in-with-claude-setup">
  Register your product as an OAuth app and get its client ID
</Card>

## Let people sign up from your connector

When someone adds your connector from its listing or from a suggestion in a chat, a dialog box in Claude offers **Continue with Claude**. Your connector’s authorization server, which handles its login, then signs the person in with Claude and creates their account. They return to Claude with the connector connected.

The dialog box stays off for your listing until you [ask Anthropic to turn it on](https://platform.claude.com/docs/en/manage-claude/oauth-apps/sign-in-from-your-connector-test#turn-on-the-dialog-box).

For the benefits and what your users see, read [Add Claude as a sign-in option for your connector](https://claude.com/docs/connectors/building/sign-in-with-claude). To build the flow, follow [Let people sign up from your connector](https://platform.claude.com/docs/en/manage-claude/oauth-apps/sign-in-from-your-connector).

## Let people sign in from your product

Add a [Claude sign-in button](https://platform.claude.com/docs/en/manage-claude/oauth-apps/buttons#sign-in-with-claude) to your login page. For each click, your app sends the user to Claude, exchanges the returned code for an ID token, and finds or creates their account. For the steps and code samples, follow [How to sign users in](https://platform.claude.com/docs/en/manage-claude/oauth-apps/sign-in-with-claude-flow).

To get new ID tokens later, such as to check that the user’s access hasn’t ended, ask for [offline access](https://platform.claude.com/docs/en/manage-claude/oauth-apps/sign-in-with-claude-flow#refresh-token). A sign-in with offline access makes a [sign-in connection](https://platform.claude.com/docs/en/manage-claude/oauth-apps/sign-in-with-claude-connections), which you or the user can end.

## Open your app to any Claude user

A new app starts in testing, where only its test users can sign in. To let other people sign in, you publish the app and Anthropic reviews it. See [Publish the app for review](https://platform.claude.com/docs/en/manage-claude/oauth-apps/sign-in-with-claude-setup#publish-the-app).

## Considerations

Check these points before you build:

* **Your organization:** You need a Claude Console organization on the first-party Claude API (`api.anthropic.com`). See the [setup requirements](https://platform.claude.com/docs/en/manage-claude/oauth-apps/sign-in-with-claude-setup#prerequisites).
* **Your users:** Some people in Claude Enterprise organizations [can’t sign in with Claude](https://platform.claude.com/docs/en/manage-claude/oauth-apps/sign-in-with-claude-scopes-tokens-and-claims#errors), even if they signed up that way earlier. Give every account another way to log in.
* **Your connector’s reach:** Some people [never see the dialog box](https://platform.claude.com/docs/en/manage-claude/oauth-apps/sign-in-from-your-connector-test#when-claude-doesnt-send-the-parameter), such as members of Claude Enterprise organizations and people on the Claude mobile apps.
* **Your apps:** If a desktop, mobile, or CLI app [waits for the sign-in’s result](https://platform.claude.com/docs/en/manage-claude/oauth-apps/sign-in-with-claude-flow#if-an-app-starts-the-sign-in), don’t let it get the result from your back end, such as by polling. Someone else could sign in as your user.

## Reference

<CardGroup cols={2}>
  <Card title="Sign-in scopes, tokens, and claims" icon="book" href="https://platform.claude.com/docs/en/manage-claude/oauth-apps/sign-in-with-claude-scopes-tokens-and-claims">
    The values that sign-in requests and ID tokens use
  </Card>

  <Card title="OAuth endpoints and parameters" icon="book" href="https://platform.claude.com/docs/en/manage-claude/oauth-apps/endpoints-and-parameters">
    Endpoints, client authentication, and errors
  </Card>
</CardGroup>