---
title: Let people sign up from your connector
url: https://platform.claude.com/docs/en/manage-claude/oauth-apps/sign-in-from-your-connector
description: Let new users sign up for your application while they add your connector in Claude.
---

<Warning>
  Signing in with Claude is a Beta Service: prerelease software provided under your agreement with Anthropic, such as the [Commercial Terms of Service](https://www.anthropic.com/legal/commercial-terms), and the [Service Specific Terms](https://www.anthropic.com/legal/service-specific-terms). Endpoints, parameters, and behavior can change during the beta. It might not be suitable for production use.
</Warning>

New users can [sign up with Claude](https://platform.claude.com/docs/en/manage-claude/oauth-apps/sign-in-with-claude) while they add your connector. When someone adds it from the [Connectors Directory](https://claude.com/docs/connectors/directory) or a [chat suggestion](https://claude.com/docs/connectors/building/directory-vs-custom#suggested-connectors), a dialog box offers **Continue with Claude**.

For the benefits and what your users see, start with [Add Claude as a sign-in option for your connector](https://claude.com/docs/connectors/building/sign-in-with-claude). This page covers what you build.

## How sign-up from your connector works

The flow starts with the person’s choice in Claude’s dialog box:

* **Continue with Claude** adds the parameter `idp_hint=claude` to the request that Claude sends you. It asks you to sign the person in with Claude and skip your login form.
* **Use a different login** leaves the parameter out.

Signing in with Claude takes two separate requests, the second inside the first:

* **Claude’s request** goes to your authorization server and asks for access to the person’s account with you.
* **Your sign-in request** goes to `auth.claude.com` and asks who the person is. They approve it on Claude’s approval page.

Claude’s request is the same from [every place that displays the dialog box](https://claude.com/docs/connectors/building/sign-in-with-claude#where-claude-offers-the-sign-in-option), so one implementation covers them all.

## Before you begin

You need all of the following:

* A remote connector whose listing has **Authentication requirement** set to **Always required**.
* No form in Claude before the connector connects, such as a region picker or a field for a server URL.
* A [Verified listing](https://claude.com/docs/connectors/verification#list-your-own-connector) for that connector, not a Community listing. The listing must be published and have one server address.
* The Admin role in a [Claude Console organization](https://platform.claude.com/docs/en/manage-claude/oauth-apps/sign-in-with-claude-setup#prerequisites).
* A homepage on a [domain that you can prove you control](https://platform.claude.com/docs/en/manage-claude/oauth-apps/sign-in-with-claude-setup#check-the-app-first).
* Control of your authorization endpoint and login page, even if a vendor hosts them.
* For a [confidential client](https://platform.claude.com/docs/en/manage-claude/oauth-apps/sign-in-with-claude-setup#choose-a-client-type), a way for your authorization server to [authenticate as your app](https://platform.claude.com/docs/en/manage-claude/oauth-apps/endpoints-and-parameters#client-authentication), such as a client secret or client assertions from AWS, Google Cloud, or Kubernetes.
* A permission screen: the page where a person allows an OAuth client, such as Claude, to access their account with you.
* A test server: a copy of your connector and its authorization server that your listing doesn’t use.
* For testing and review, a Console Admin who [manages your listing](https://platform.claude.com/docs/en/manage-claude/oauth-apps/sign-in-from-your-connector-test#before-you-begin) on claude.ai with the same Claude account.

## Step 1: Set up your OAuth app

Use one OAuth app in the Claude Console for both your product and your connector. Each app gives a person a different identifier (`sub`), so two apps can lead to two accounts. To get the app ready for your connector, follow these steps:

<Steps>
  <Step title="Open or create the app">
    Use the first case that fits:

    * If your product already supports signing in with Claude, open that app, even if you have a separate app for Linked billing.
    * Otherwise, [create an app that is a confidential client](https://platform.claude.com/docs/en/manage-claude/oauth-apps/sign-in-with-claude-setup).
  </Step>

  <Step title="Add the redirect URI">
    <Warning>
      On a live app, a new redirect URI can start a review, which can limit sign-in to test users. First, see [Change a live app](https://platform.claude.com/docs/en/manage-claude/oauth-apps/sign-in-with-claude-setup#change-a-live-app).
    </Warning>

    On the **Settings** tab, add a redirect URI that points to your authorization server unless a registered one already does. Click **Save changes**.
  </Step>

  <Step title="Set up client authentication">
    For a confidential client, [set up client authentication](https://platform.claude.com/docs/en/manage-claude/oauth-apps/sign-in-with-claude-setup#set-up-client-authentication) so that it accepts your authorization server too.
  </Step>

  <Step title="Set who can sign in">
    Check the **Who can link** setting on the **Settings** tab:

    * **Limited to your organization:** Opening the app can stop members who aren’t test users from signing in until Anthropic approves it. To go ahead, [open the app to other people](https://platform.claude.com/docs/en/manage-claude/oauth-apps/sign-in-with-claude-setup#open-an-organization-app).
    * **Test users only:** [Add your test users](https://platform.claude.com/docs/en/manage-claude/oauth-apps/sign-in-with-claude-setup#manage-test-users).
  </Step>
</Steps>

### Create a test app

For your test server, create a separate app of the same client type and set it up the same way. Use the test server’s redirect URI, and give the server this app’s client ID. You don’t need to publish the test app.

## Step 2: Add a Claude button to your login page

Add a [Claude sign-in button](https://platform.claude.com/docs/en/manage-claude/oauth-apps/buttons#sign-in-with-claude) next to your other options. People who signed up with Claude have no password with you, so they need this button when they come back. [Some people never see the dialog box](https://platform.claude.com/docs/en/manage-claude/oauth-apps/sign-in-from-your-connector-test#when-claude-doesnt-send-the-parameter), so keep the page working for them. Also, [plan for people who lose access to Claude](https://platform.claude.com/docs/en/manage-claude/oauth-apps/sign-in-with-claude-flow#lost-access).

### Optional: Add a Continue with Claude page

When Claude sends `idp_hint=claude`, you can redirect the person straight to Claude’s approval page. If you want them to see your site first, show a page with one button that uses any of the [allowed phrases](https://platform.claude.com/docs/en/manage-claude/oauth-apps/buttons#sign-in-with-claude). Name your product on it because people might arrive from a plugin (a bundle of connectors and tools) that you didn’t publish.

## Step 3: Handle Claude’s request

If the person clicked **Continue with Claude**, Claude sends the browser to your authorization endpoint with `idp_hint=claude`. Here, `CLAUDE_CLIENT_ID` is the client ID that your server uses for Claude, not your OAuth app’s client ID:

```text wrap
https://auth.example.com/authorize?response_type=code&client_id=CLAUDE_CLIENT_ID&...&idp_hint=claude
```

To sign the person in and complete the connection, handle each of Claude’s requests in this order:

<Steps>
  <Step title="Save Claude’s request">
    Validate Claude’s request like any other authorization request. Save it and the current time in the browser session under a new random value. Carry that value in your pages so that two open tabs don’t mix.
  </Step>

  <Step title="Choose what happens first">
    Use the first case that fits:

    * If the person is logged in to your product, skip to your permission screen. You can instead treat them as logged out.
    * If the request has `idp_hint=claude`, send your sign-in request right away, or show your [optional page](https://platform.claude.com/docs/en/manage-claude/oauth-apps/sign-in-from-your-connector#continue-page) first. Act on the parameter only once for each saved request so that the person can’t get stuck in a redirect loop.
    * Otherwise, show your login page. If the person clicks its Claude button, continue to the next step. If they log in another way, skip to your permission screen.
  </Step>

  <Step title="Send your sign-in request">
    Build the request as [Send your user to Claude to sign in](https://platform.claude.com/docs/en/manage-claude/oauth-apps/sign-in-with-claude-flow#start-the-sign-in) describes, with these changes:

    * Send the redirect URI that points to your authorization server.
    * Send the random value as your `state` in place of the one that the sample creates.
    * Store your `nonce` and code verifier under the random value.
    * Don’t reuse any value from Claude’s request.
    * Leave `offline_access` out of `scope` because a new sign-in with it can end your product’s [refresh token for the person](https://platform.claude.com/docs/en/manage-claude/oauth-apps/sign-in-with-claude-scopes-tokens-and-claims#refresh-rules). To get one, request it when the person signs in from your product.
  </Step>

  <Step title="Sign the person in">
    To identify the person when they return, follow these steps:

    1. Find Claude’s request by your `state`, and [check the callback’s `iss`](https://platform.claude.com/docs/en/manage-claude/oauth-apps/sign-in-with-claude-flow#handle-the-callback).
    2. [Exchange the code](https://platform.claude.com/docs/en/manage-claude/oauth-apps/sign-in-with-claude-flow#exchange-the-code-for-tokens) and [validate the ID token](https://platform.claude.com/docs/en/manage-claude/oauth-apps/sign-in-with-claude-flow#validate-the-id-token).
    3. [Look for their account](https://platform.claude.com/docs/en/manage-claude/oauth-apps/sign-in-with-claude-flow#map-the-user-to-your-own-account-data-model) by `sub` and then by email address. A matching address can [need a login first](https://platform.claude.com/docs/en/manage-claude/oauth-apps/sign-in-from-your-connector#handle-other-outcomes).
    4. If they have none, [present your privacy policy and your own terms](https://platform.claude.com/docs/en/manage-claude/oauth-apps/sign-in-with-claude-flow#sign-in-data) before you create one.

    If your server resets the session at login, carry Claude’s request over to the new session.
  </Step>

  <Step title="Show your sign-up steps">
    For a new account, show your sign-up steps, if you have them, in the same browser session. Keep them short because Claude’s request lasts 30 minutes.
  </Step>

  <Step title="Always show your permission screen">
    Anyone can add `idp_hint=claude` to a URL, so the parameter proves nothing about the person or the OAuth client that sent the request. This screen is where the person can see which client is asking for access, in case it isn’t Claude. Show these details:

    * The client’s name
    * The host of the client’s `redirect_uri`
    * The email address of the person’s account with you
  </Step>

  <Step title="Protect your permission screen">
    Someone can trick a browser into logging in to the wrong account, such as with an emailed sign-in link. The email address on the screen lets the person notice. To make sure that the account they see is the one that connects, add these protections:

    * Make the allow button a `POST` form that your cross-site request forgery (CSRF) protection covers, with a token tied to the session.
    * Put the displayed account’s ID in the form. When the form arrives, continue only if that ID matches the account that’s logged in to this browser’s session. Otherwise, show your login page, or show the screen again for the logged-in account.
    * Don’t let other sites show the screen in a frame.
  </Step>

  <Step title="Complete Claude’s request">
    If you saved Claude’s request less than 30 minutes ago, redirect to its `redirect_uri` with your authorization code and Claude’s `state`. Use status 302 or 303 for any redirect after the form because a 307 sends the form’s contents to the client.
  </Step>
</Steps>

Your pages might open in a small browser window or a phone’s browser, so check that they work at that size.

### Handle other outcomes

Unless a row says otherwise, a redirect in this table uses the `redirect_uri` and `state` from Claude’s request.

| Outcome | What to do |
| ----- | ----- |
| The email address matches an existing account, and the person must [log in to that account](https://platform.claude.com/docs/en/manage-claude/oauth-apps/sign-in-with-claude-flow#map-the-user-to-your-own-account-data-model) first | Keep Claude’s request and ask for a new login. If they log in to that account, link it and continue at your permission screen. If they log in to another account, don’t link it. |
| You treated a logged-in person as logged out, and they sign in as someone else | You decide which account to use. Log the person in to it, and name it on your permission screen. Don’t store the `sub` on the account that the browser was already logged in to. |
| Your sign-in request returns [`access_denied`](https://platform.claude.com/docs/en/manage-claude/oauth-apps/sign-in-with-claude-scopes-tokens-and-claims#errors) | Keep Claude’s request and show your login page with a way to cancel. If the person cancels, redirect with `error=access_denied`. |
| The person declines on your permission screen | Redirect with `error=access_denied`. |
| Your sign-in request fails for another reason | Keep Claude’s request and offer to try again. If it still fails, redirect with `error=server_error`. |
| The returned `state` matches neither a saved request nor a flow that your product started, or `iss` is missing or wrong | Redirect to an error page on your own site, not to Claude’s `redirect_uri`. |
| You saved Claude’s request more than 30 minutes before the redirect | Don’t redirect, because Claude refuses it. Ask the person to connect again from Claude. |

## Check the result on your test server

Deploy your changes to your test server. You need the following:

* A browser that isn’t logged in to your product
* A Claude account whose email address has no account on the test server and is on the test app’s **Test users** list

To check the flow, follow these steps:

<Steps>
  <Step title="Connect the test server">
    As that Claude account, add your test server to Claude as a custom connector and connect it.
  </Step>

  <Step title="Add the parameter">
    When the browser reaches your authorization endpoint, add `&idp_hint=claude` to the URL and load it again. If the endpoint redirects at once, copy its URL from the browser’s network panel. If you have a **Continue with Claude** page, click its button.
  </Step>

  <Step title="Sign in and approve">
    Sign in with that Claude account. You should see Claude’s approval page. After you approve the request, you should see your sign-up steps, if you have them, and then your permission screen. Check that your privacy policy and terms appeared before the account was created.
  </Step>

  <Step title="Allow access">
    You should return to Claude with the connector connected. Then, remove the custom connector.
  </Step>
</Steps>

If a step doesn’t give the result that it describes, see [Connector troubleshooting](https://platform.claude.com/docs/en/manage-claude/oauth-apps/sign-in-from-your-connector-test#troubleshooting).

The dialog box stays off for your listing until you [test it and ask Anthropic to turn it on](https://platform.claude.com/docs/en/manage-claude/oauth-apps/sign-in-from-your-connector-test).

## If people sign in from your product first

Signing in to your product doesn’t add your connector to Claude. To help your users add it, put a **Connect to Claude** button on the page that follows sign-in, and link it to your listing URL:

```text wrap
https://claude.ai/directory/connectors/SLUG
```

Replace `SLUG` with your listing’s slug. For more about this URL, see [Share an install link](https://claude.com/docs/connectors/building/directory-vs-custom#share-an-install-link).

## Next steps

<CardGroup cols={2}>
  <Card title="Test and turn on sign-up from your connector" icon="check" href="https://platform.claude.com/docs/en/manage-claude/oauth-apps/sign-in-from-your-connector-test">
    Test with your listing and ask Anthropic for the dialog box
  </Card>
</CardGroup>