---
title: Set up and publish your sign-in app
url: https://platform.claude.com/docs/en/manage-claude/oauth-apps/sign-in-with-claude-setup
description: Create your OAuth app, test it, and open it to your users.
---

<Warning>
  Signing in with Claude is a Beta Service: prerelease software provided under your agreement with Anthropic, such as the [Commercial Terms of Service](https://www.anthropic.com/legal/commercial-terms), and the [Service Specific Terms](https://www.anthropic.com/legal/service-specific-terms). Endpoints, parameters, and behavior can change during the beta. It might not be suitable for production use.
</Warning>

To support [signing in with Claude](https://platform.claude.com/docs/en/manage-claude/oauth-apps/sign-in-with-claude), create an OAuth app in the Claude Console (Steps 1–3), and then [write the sign-in code](https://platform.claude.com/docs/en/manage-claude/oauth-apps/sign-in-with-claude-setup#write-the-code) that uses it (Step 4). After that, test it (Step 5) and publish it (Step 6).

## Before you begin

You create the app in a [Claude Console](https://platform.claude.com/) organization, not in a claude.ai organization. The organization must be on the first-party Claude API (`api.anthropic.com`). If you use Claude only through a cloud platform, create a separate organization on the Claude API for the app.

You also need the following:

* The Admin role in that organization.
* For an app with a back end, a way to [authenticate as your app](https://platform.claude.com/docs/en/manage-claude/oauth-apps/endpoints-and-parameters#client-authentication): either a client secret that you create in the Console or a signed JWT. The JWT comes from an [identity provider](https://platform.claude.com/docs/en/manage-claude/oauth-apps/sign-in-with-claude-setup#set-up-client-authentication) such as AWS, Google Cloud, or Kubernetes.

## Step 1: Choose a client type

The type depends on whether your app has a back end, a server that you run:

* **Your app has a back end:** Choose a confidential client. Your back end authenticates your app with a signed JWT, called a client assertion (`private_key_jwt`), or with a client secret. You set it up in Step 3. Only this type can add Linked billing.
* **Your app runs only in a browser:** Add a back end and choose a confidential client, even though the Console lists browsers under **Public client**. The token endpoint doesn’t support CORS.
* **Your desktop, mobile, or CLI app has no back end:** Choose a public client. It sends no credential, so it skips Step 3. See [Public clients](https://platform.claude.com/docs/en/manage-claude/oauth-apps/sign-in-with-claude-scopes-tokens-and-claims#public-clients).

## Step 2: Create the app

<Warning>
  Each app receives a different user identifier (`sub`) for the same person, so two apps can lead to two accounts. Keep sign-in on one production app for the life of your integration.
</Warning>

To create the app, follow these steps:

<Steps>
  <Step title="Fill in the form">
    Open the [OAuth apps](https://platform.claude.com/customers/oauth-apps) page in the Claude Console and click **Create**. Enter these values:

    * **App name:** The name that your users see when they approve a sign-in.
    * **What the app can do:** Only **Sign in with Claude for individuals**.
    * **Authentication mode:** The [client type that you chose](https://platform.claude.com/docs/en/manage-claude/oauth-apps/sign-in-with-claude-setup#choose-a-client-type).
    * **Redirect URI:** The address in your product or on your connector’s authorization server that the browser returns to after sign-in. See the [redirect URI rules](https://platform.claude.com/docs/en/manage-claude/oauth-apps/endpoints-and-parameters#redirect-uri-rules).
  </Step>

  <Step title="Accept the terms">
    Select the checkbox to accept the [Linked Identity Terms](https://www.anthropic.com/legal/linked-identity-terms) (the terms for signing in with Claude) on behalf of your organization.
  </Step>

  <Step title="Complete the form">
    The last clicks depend on your client type:

    * **Confidential client:** Click **Continue** and then click **Skip for now**. You set up client authentication in Step 3.
    * **Public client:** Click **Create**.
  </Step>

  <Step title="Copy the client ID">
    It’s on the new app’s page, and it’s public.
  </Step>

  <Step title="Add your homepage and logo">
    On the **Appearance** tab, add your app’s homepage and click **Save changes**. Then, upload its logo.
  </Step>

  <Step title="Add any other redirect URI">
    If your product and your connector use different redirect URIs, add the other one on the **Settings** tab and click **Save changes**.
  </Step>
</Steps>

## Step 3: Set up client authentication

A public client skips this step. A confidential client uses one of these methods.

### Use a client secret

Click **Create client secret** on the app’s **Client authentication** tab and follow the prompts. Copy the secret because the Console displays it only once. Keep it on your back end and out of your source code.

Send it in the request body as `client_secret`, in place of the `client_assertion_type` and `client_assertion` fields. HTTP Basic authentication isn’t supported.

### Use a signed JWT

Your back end proves that a request to `auth.claude.com` comes from your app by sending a client assertion. A client assertion is a short-lived JWT that your identity provider issues to your back end. To set up client authentication, follow these steps:

<Steps>
  <Step title="Select your identity provider">
    On the app’s **Client authentication** tab, select your **Identity provider**, the issuer that signs your back end’s tokens, such as AWS, Google Cloud, or Kubernetes. To add one, click **Register a new issuer**, fill it in, and click **Register**, or see [Workload Identity Federation](https://platform.claude.com/docs/en/manage-claude/workload-identity-federation).
  </Step>

  <Step title="Set which tokens match">
    Set a **Subject pattern** that your back end’s tokens match in their `sub` claim, or set claim conditions under **Advanced match options**. `auth.claude.com` accepts any token from your identity provider that matches them, so make them as narrow as your back end allows. For the pattern’s syntax, see [Rule matching semantics](https://platform.claude.com/docs/en/manage-claude/wif-reference#rule-matching-semantics).
  </Step>

  <Step title="Save the settings">
    Click **Save**. The tab then displays the **Expected audience**.
  </Step>

  <Step title="Issue client assertions">
    Have your identity provider issue your back end’s client assertions with exactly that audience in their `aud` claim. Keep their lifetime short, within your issuer’s [maximum lifetime](https://platform.claude.com/docs/en/manage-claude/wif-reference#jwt-verification), 1 hour by default: anyone who intercepts a client assertion can use it until it expires.
  </Step>
</Steps>

For every claim that a client assertion must contain, see [Client assertion claims](https://platform.claude.com/docs/en/manage-claude/oauth-apps/endpoints-and-parameters#client-assertion-claims).

For how each provider issues the token, see the guides in [Identity providers](https://platform.claude.com/docs/en/manage-claude/workload-identity-federation#identity-providers). Another OpenID Connect (OIDC) provider works as a [federation issuer](https://platform.claude.com/docs/en/manage-claude/workload-identity-federation#federation-issuers) if it lets you set the JWT’s audience.

## Step 4: Write the sign-in code

Add the code that sends users to Claude and signs them in:

* **From your app or website:** Follow [How to sign users in](https://platform.claude.com/docs/en/manage-claude/oauth-apps/sign-in-with-claude-flow).
* **From your connector:** Follow [Let people sign up from your connector](https://platform.claude.com/docs/en/manage-claude/oauth-apps/sign-in-from-your-connector), which builds on those steps.

## Step 5: Add test users and test

A new app starts in testing, where only its test users can sign in. The person who created the app is already one. To add others, including colleagues, find **Test users** on the app’s **Settings** tab. Enter each person’s Claude account email address and click **Add**. Then, click **Save changes**. For the list’s limits, see [Test user rules](https://platform.claude.com/docs/en/manage-claude/oauth-apps/sign-in-with-claude-setup#test-user-rules).

To test, sign in as one of them. Claude’s approval page should display your app’s name, and the token response should hold an `id_token`.

## Step 6: Publish the app for review

After you test sign-in, publish the app so that any Claude user can sign in. For Linked billing, organization-only apps, invoiced billing, or an EU default workspace, first see [Apps that work differently](https://platform.claude.com/docs/en/manage-claude/oauth-apps/sign-in-with-claude-setup#other-ways-to-publish).

### Check the app first

Publishing can ask you to add a DNS record that proves you control your app’s domain. A DNS change can take up to 48 hours to take effect, so start well before you need the app to be live. To set the homepage and get the record early, use the **Prove your domain** step in the checklist on the app’s page.

Before you publish, check the homepage:

* It’s set in that step or on the **Appearance** tab.
* It’s on a domain of your own. A hosting service’s shared domain doesn’t qualify.
* You can change the DNS records of its domain, unless your organization has already proven it.

Check these things too:

* The homepage’s hostname is final, and every redirect URI that you need is registered. [Later changes](https://platform.claude.com/docs/en/manage-claude/oauth-apps/sign-in-with-claude-setup#change-a-live-app) can start a review and limit sign-in, and a new redirect URI must then be on a [proven domain](https://platform.claude.com/docs/en/manage-claude/oauth-apps/sign-in-with-claude-setup#domain-rules).
* A confidential client has [client authentication](https://platform.claude.com/docs/en/manage-claude/oauth-apps/sign-in-with-claude-setup#set-up-client-authentication) set up.
* You’re in your organization’s [default workspace](https://platform.claude.com/docs/en/manage-claude/workspaces#how-workspaces-work). The Console can’t send a review from another one.

### Send the app for review

To publish the app, follow these steps:

<Steps>
  <Step title="Start the submission">
    Save any unsaved changes on the app’s tabs because the Console doesn’t let you publish until you do. Then, click **Submit for review** on the app’s page.
  </Step>

  <Step title="Prove your domain">
    If the dialog box displays **Prove your domain**, add the TXT record that it gives you where you manage your domain’s DNS. Then, click **Check**. When the domain reads **Proven**, click **Continue**.
  </Step>

  <Step title="Choose whether to include connectors">
    If the dialog box displays **Include your connectors**, see [Submit connectors with the app’s review](https://platform.claude.com/docs/en/manage-claude/oauth-apps/sign-in-from-your-connector-test#include-connectors) before you select any.
  </Step>

  <Step title="Submit the app">
    If the dialog box displays a checkbox to accept terms, select it. Then, click **Submit for review**.
  </Step>
</Steps>

If the domain doesn’t read **Proven**, see the Linked billing section [If you can’t prove the domain](https://platform.claude.com/docs/en/manage-claude/oauth-apps/linked-billing/test-and-publish#if-you-cant-prove-the-domain), which applies to your app too.

The app’s status is then **In review**, unless Anthropic approves it at once. Your test users can still sign in. Anthropic usually emails the result to the person who published the app:

* **Active:** Any Claude user can sign in.
* **Not approved:** Only test users can sign in. To ask for another review, contact [Anthropic support](https://support.claude.com/en/articles/9015913-how-to-get-support).

## Change a live app

These changes save at once and send a live app back to review:

* A new name, logo, or homepage
* A new redirect URI, unless the [domain rules](https://platform.claude.com/docs/en/manage-claude/oauth-apps/sign-in-with-claude-setup#domain-rules) exempt it

During the review, people can usually still sign in, but they see your homepage’s hostname in place of the app’s name and logo.

<Warning>
  A new homepage hostname limits sign-in to test users until Anthropic approves it.
</Warning>

Only test users can sign in if any of these occurs:

* You add, remove, or change the homepage’s hostname, including `www.` or another subdomain. Changing it back doesn’t lift the limit.
* The homepage’s hostname contains or imitates `claude` or `anthropic`.
* Anthropic declines the change or hasn’t approved it after 14 days. Another change doesn’t restart the 14 days.

## Limit the app to your organization or open it

An app for members of your Claude Console organization needs no review. On the **Settings** tab, under **Who can link**, select your organization and save. The status then reads **Active**, but nobody else can sign in.

<Warning>
  Opening the app to other people later can stop members from signing in until Anthropic approves it.
</Warning>

To open the app, select whichever of these options is available under **Who can link**:

* **Any Claude user:** Available if Anthropic has approved the app. The homepage must be on a proven domain.
* **Test users only:** Available if it hasn’t. Add up to 10 members under **Test users** before you save, and then [publish the app](https://platform.claude.com/docs/en/manage-claude/oauth-apps/sign-in-with-claude-setup#publish-the-app).

## Rules and special cases

### Apps that work differently

Publishing and changes work differently in these cases:

| Case | What differs |
| ----- | ----- |
| The app also offers Linked billing | Follow [Test and publish your app](https://platform.claude.com/docs/en/manage-claude/oauth-apps/linked-billing/test-and-publish) for Linked billing. The sign-in rules on this page still apply. |
| Only your organization’s members sign in | The app [needs no review to go live](https://platform.claude.com/docs/en/manage-claude/oauth-apps/sign-in-with-claude-setup#open-an-organization-app), and members can sign in during a change’s review. |
| Anthropic invoices your organization | The app is live as soon as you publish it, and changes need no review. See [If your organization has invoiced billing](https://platform.claude.com/docs/en/manage-claude/oauth-apps/linked-billing/test-and-publish#with-invoiced-billing). |
| Your default workspace is in the EU | The Console can’t send an app or a change for review. Contact [Anthropic support](https://support.claude.com/en/articles/9015913-how-to-get-support). |

### Test user rules

The **Test users** list has these rules:

* It holds up to 10 people.
* An address must match the account’s address exactly, but letter case doesn’t matter. `name+test@example.com` is a different address from `name@example.com`.
* Anyone who isn’t on it sees a message that the app is in testing. If they return to your app, it receives `access_denied`.
* After you remove an address, tokens that your app holds for that person might work until they expire.

### Domain rules

A domain is a hostname without a leading `www.`, so a homepage at `https://www.example.com` has the domain `example.com`. Your app’s domain is the domain of its homepage. A proven domain covers itself and its subdomains, and it stays proven.

To publish, you prove only the homepage’s domain. A redirect URI can be on another domain, such as an authentication vendor’s. To send a change for review, you need the homepage on a proven domain, unless you only remove the homepage or logo.

After the app is live, these rules apply to redirect URI changes:

| Change | Must be on a proven domain | Starts a review of a live app |
| ----- | ----- | ----- |
| Add a URI on `localhost`, `127.0.0.1`, or `[::1]` | Nothing | No |
| Add a URI under the same proven domain as the homepage or a registered redirect URI | The new URI and the homepage | No |
| Add a URI on any other domain | The new URI and the homepage | Yes |
| Remove or reorder URIs | Nothing | No |

During a review, any redirect URI change needs the homepage on a proven domain. So does each new URI that isn’t local. Registered URIs need no proof.