---
title: Sign-in connections
url: https://platform.claude.com/docs/en/manage-claude/oauth-apps/sign-in-with-claude-connections
description: Find a user's link to your app, unlink them, and handle a link that ends.
---

<Warning>
  Signing in with Claude is a Beta Service: prerelease software provided under your agreement with Anthropic, such as the [Commercial Terms of Service](https://www.anthropic.com/legal/commercial-terms), and the [Service Specific Terms](https://www.anthropic.com/legal/service-specific-terms). Endpoints, parameters, and behavior can change during the beta. It might not be suitable for production use.
</Warning>

A sign-in connection is the record of a lasting link between your app and a user’s Claude account. After the user [signs in with Claude](https://platform.claude.com/docs/en/manage-claude/oauth-apps/sign-in-with-claude), it lets your app get new ID tokens without another sign-in. You or the user can end it by unlinking the app.

## When sign-in connections affect you

Sign-in connections matter when you:

* Store refresh tokens for your users
* Help a user who asks whether your app is linked to their account
* Need to end your app’s access for one user, such as after a token leaks
* Get an error from a refresh that worked before

Follow [How to sign users in](https://platform.claude.com/docs/en/manage-claude/oauth-apps/sign-in-with-claude-flow) when you need a user’s details only at sign-in. Follow [Manage linked customers](https://platform.claude.com/docs/en/manage-claude/oauth-apps/linked-billing/manage-customers) when an organization linked your app for billing.

## How sign-in connections work

Say a user signs in and approves [offline access](https://platform.claude.com/docs/en/manage-claude/oauth-apps/sign-in-with-claude-flow#refresh-token), which lets your app keep its access. Anthropic makes a connection, and the tokens from that sign-in and every refresh belong to it. A sign-in without offline access makes no connection.

This page covers sign-ins that ask only for [sign-in scopes](https://platform.claude.com/docs/en/manage-claude/oauth-apps/sign-in-with-claude-scopes-tokens-and-claims#scopes). The connection belongs to the user, not to an organization, and each user has at most one sign-in connection with your app. A later sign-in works like this:

* **With offline access:** The connection keeps its ID and takes the new scopes. The sign-in [ends the earlier tokens](https://platform.claude.com/docs/en/manage-claude/oauth-apps/sign-in-with-claude-scopes-tokens-and-claims#refresh-rules), so store only the user’s newest refresh token.
* **Without offline access:** The connection and its tokens don’t change.

## View sign-in connections

With the Admin role, open your app from the [OAuth apps](https://platform.claude.com/customers/oauth-apps) page in the Claude Console. Two tabs show connections:

* **Overview:** The **Linked customers** section lists active connections of every type. A sign-in connection has the type `individual`, and its row doesn’t name the user.
* **User events:** Each sign-in from the last 28 days shows its **Connection ID** if it has one. With the `openid` scope, **Identity** shows the `sub` from the user’s [ID token claims](https://platform.claude.com/docs/en/manage-claude/oauth-apps/sign-in-with-claude-scopes-tokens-and-claims#id-token-claims).

## Unlink a user

<Warning>
  You can’t undo an unlink. To link again, the user has to sign in and approve offline access, which makes a new connection.
</Warning>

Whoever unlinks, this is what happens to the user’s tokens:

| Token | After the connection ends |
| ----- | ----- |
| The refresh token | Stops working at once |
| The access token | Stops working within a few minutes |
| The ID token | Stays valid until it expires, 10 minutes after issue |

Unlinking doesn’t block the user or change their `sub`. To stop them from signing in again, block that `sub` in your app.

### From your app

Send the user’s newest refresh token as `token` to the revocation endpoint. Include your client ID and client authentication. To supply the client assertion or use another kind of client, see [Before you begin](https://platform.claude.com/docs/en/manage-claude/oauth-apps/sign-in-with-claude-flow#code-snippet-initialization) in How to sign users in.

<CodeGroup exclude="shell:CLI">
  ```bash cURL
  curl https://auth.claude.com/v1/oauth/revoke \
    -H "content-type: application/json" \
    -d @- <<'JSON'
  {
    "token": "YOUR_USERS_REFRESH_TOKEN",
    "client_id": "clid_01ABcDeFgHiJkLmNoPqRsTuV",
    "client_assertion_type": "urn:ietf:params:oauth:client-assertion-type:jwt-bearer",
    "client_assertion": "YOUR_CLIENT_ASSERTION_JWT"
  }
  JSON
  ```

  <CodeGroupItem language="CLI">
    The `ant` CLI has no command for `auth.claude.com`. Send the request with cURL or in your application’s language.
  </CodeGroupItem>

  ```python Python
  # Needs httpx
  import os
  from pathlib import Path

  import httpx

  assertion_file = Path(os.environ["CLIENT_ASSERTION_FILE"])

  response = httpx.post(
      "https://auth.claude.com/v1/oauth/revoke",
      json={
          "token": os.environ["USER_REFRESH_TOKEN"],
          "client_id": "clid_01ABcDeFgHiJkLmNoPqRsTuV",
          "client_assertion_type": "urn:ietf:params:oauth:client-assertion-type:jwt-bearer",
          "client_assertion": assertion_file.read_text().strip(),
      },
      timeout=10,
  )
  if not response.is_success:
      # Report the error code only, to keep the response body out of logs
      try:
          error = response.json().get("error")
      except ValueError:
          error = None
      code = error if isinstance(error, str) else ""
      raise RuntimeError(f"Revoke failed: {response.status_code} {code}")

  print(response.json()["revoked_connection_ids"])
  ```

  ```typescript TypeScript
  import { readFile } from "node:fs/promises";

  const jwt = await readFile(process.env.CLIENT_ASSERTION_FILE!, "utf8");

  const response = await fetch("https://auth.claude.com/v1/oauth/revoke", {
    method: "POST",
    redirect: "error",
    signal: AbortSignal.timeout(10_000),
    headers: { "content-type": "application/json" },
    body: JSON.stringify({
      token: process.env.USER_REFRESH_TOKEN,
      client_id: "clid_01ABcDeFgHiJkLmNoPqRsTuV",
      client_assertion_type: "urn:ietf:params:oauth:client-assertion-type:jwt-bearer",
      client_assertion: jwt.trim()
    })
  });
  if (!response.ok) {
    // Report the error code only, to keep the response body out of logs
    const { error }: { error?: unknown } = await response
      .text()
      .then((body) => JSON.parse(body))
      .catch(() => ({}));
    const code = typeof error === "string" ? error : "";
    throw new Error(`Revoke failed: ${response.status} ${code}`);
  }

  const result: { revoked_connection_ids: string[] } = JSON.parse(await response.text());
  console.log(result.revoked_connection_ids);
  ```

  ```csharp C#
  using System.Net.Http.Json;
  using System.Text.Json;

  var assertionFile = Environment.GetEnvironmentVariable("CLIENT_ASSERTION_FILE")!;
  var jwt = await File.ReadAllTextAsync(assertionFile);

  // Never send the client assertion on to another address
  using var http = new HttpClient(new HttpClientHandler { AllowAutoRedirect = false })
  {
      Timeout = TimeSpan.FromSeconds(10),
  };
  using var response = await http.PostAsJsonAsync(
      "https://auth.claude.com/v1/oauth/revoke",
      new Dictionary<string, string>
      {
          ["token"] = Environment.GetEnvironmentVariable("USER_REFRESH_TOKEN")!,
          ["client_id"] = "clid_01ABcDeFgHiJkLmNoPqRsTuV",
          ["client_assertion_type"] = "urn:ietf:params:oauth:client-assertion-type:jwt-bearer",
          ["client_assertion"] = jwt.Trim(),
      }
  );
  if (!response.IsSuccessStatusCode)
  {
      // Report the error code only, to keep the response body out of logs
      string? code = null;
      try
      {
          code = (await response.Content.ReadFromJsonAsync<Refusal>())?.Error;
      }
      catch (JsonException) { }
      throw new HttpRequestException($"Revoke failed: {(int)response.StatusCode} {code}");
  }

  var result = await response.Content.ReadFromJsonAsync<JsonElement>();
  Console.WriteLine(result.GetProperty("revoked_connection_ids"));

  record Refusal(string? Error);
  ```

  ```go Go
  import (
  	"bytes"
  	"encoding/json"
  	"fmt"
  	"log"
  	"net/http"
  	"os"
  	"strings"
  	"time"
  )

  func main() {
  	jwt, err := os.ReadFile(os.Getenv("CLIENT_ASSERTION_FILE"))
  	if err != nil {
  		log.Fatal(err)
  	}

  	body, err := json.Marshal(map[string]string{
  		"token":                 os.Getenv("USER_REFRESH_TOKEN"),
  		"client_id":             "clid_01ABcDeFgHiJkLmNoPqRsTuV",
  		"client_assertion_type": "urn:ietf:params:oauth:client-assertion-type:jwt-bearer",
  		"client_assertion":      strings.TrimSpace(string(jwt)),
  	})
  	if err != nil {
  		log.Fatal(err)
  	}

  	httpClient := &http.Client{
  		Timeout: 10 * time.Second,
  		// Never send the client assertion on to another address
  		CheckRedirect: func(*http.Request, []*http.Request) error {
  			return http.ErrUseLastResponse
  		},
  	}
  	endpoint := "https://auth.claude.com/v1/oauth/revoke"
  	response, err := httpClient.Post(endpoint, "application/json", bytes.NewReader(body))
  	if err != nil {
  		log.Fatal(err)
  	}
  	defer response.Body.Close()
  	if response.StatusCode/100 != 2 {
  		// Report the error code only, to keep the response body out of logs
  		var refusal struct{ Error string }
  		_ = json.NewDecoder(response.Body).Decode(&refusal)
  		log.Fatalf("revoke failed: %d %s", response.StatusCode, refusal.Error)
  	}

  	var result struct {
  		RevokedConnectionIDs []string `json:"revoked_connection_ids"`
  	}
  	if err := json.NewDecoder(response.Body).Decode(&result); err != nil {
  		log.Fatal(err)
  	}
  	fmt.Println(result.RevokedConnectionIDs)
  }
  ```

  ```java Java
  import module java.base;
  import module java.net.http;
  import com.fasterxml.jackson.databind.ObjectMapper; // Needs Jackson

  void main() throws Exception {
      var jwt = Files.readString(Path.of(System.getenv("CLIENT_ASSERTION_FILE")));

      var mapper = new ObjectMapper();
      var body = mapper.createObjectNode()
          .put("token", System.getenv("USER_REFRESH_TOKEN"))
          .put("client_id", "clid_01ABcDeFgHiJkLmNoPqRsTuV")
          .put("client_assertion_type", "urn:ietf:params:oauth:client-assertion-type:jwt-bearer")
          .put("client_assertion", jwt.strip());

      var request = HttpRequest.newBuilder(URI.create("https://auth.claude.com/v1/oauth/revoke"))
          .header("content-type", "application/json")
          .timeout(Duration.ofSeconds(10))
          .POST(HttpRequest.BodyPublishers.ofString(body.toString()))
          .build();
      var response = HttpClient.newHttpClient().send(request, HttpResponse.BodyHandlers.ofString());
      if (response.statusCode() / 100 != 2) {
          // Report the error code only, to keep the response body out of logs
          String code;
          try {
              code = mapper.readTree(response.body()).path("error").asText();
          } catch (IOException notJson) {
              code = "";
          }
          throw new IOException("Revoke failed: " + response.statusCode() + " " + code);
      }

      IO.println(mapper.readTree(response.body()).get("revoked_connection_ids"));
  }
  ```

  ```php PHP
  $jwt = file_get_contents((string) getenv('CLIENT_ASSERTION_FILE'))
      ?: throw new \RuntimeException("Can't read the client assertion file");

  $body = json_encode([
      'token' => getenv('USER_REFRESH_TOKEN'),
      'client_id' => 'clid_01ABcDeFgHiJkLmNoPqRsTuV',
      'client_assertion_type' => 'urn:ietf:params:oauth:client-assertion-type:jwt-bearer',
      'client_assertion' => trim($jwt),
  ], JSON_THROW_ON_ERROR);

  $context = stream_context_create(['http' => [
      'method' => 'POST',
      'header' => 'content-type: application/json',
      'content' => $body,
      'timeout' => 10,
      'follow_location' => 0, // never send the client assertion on to another address
      'ignore_errors' => true, // keep the body of an error response
  ]]);
  $response = file_get_contents('https://auth.claude.com/v1/oauth/revoke', context: $context);
  $status = http_get_last_response_headers()[0] ?? '';
  if ($response === false || !preg_match('{^HTTP/\S+ 2}', $status)) {
      // Report the error code only, to keep the response body out of logs
      $refusal = json_decode((string) $response, associative: true);
      $error = is_array($refusal) ? ($refusal['error'] ?? null) : null;
      $code = is_string($error) ? $error : '';
      throw new \RuntimeException("Revoke failed: {$status} {$code}");
  }

  /** @var array{revoked_connection_ids: list<string>} $result */
  $result = json_decode($response, associative: true, flags: JSON_THROW_ON_ERROR);
  echo json_encode($result['revoked_connection_ids']), PHP_EOL;
  ```

  ```ruby Ruby
  require "json"
  require "net/http"

  jwt = File.read(ENV.fetch("CLIENT_ASSERTION_FILE"))

  body = {
    token: ENV.fetch("USER_REFRESH_TOKEN"),
    client_id: "clid_01ABcDeFgHiJkLmNoPqRsTuV",
    client_assertion_type: "urn:ietf:params:oauth:client-assertion-type:jwt-bearer",
    client_assertion: jwt.strip
  }
  response = Net::HTTP.start("auth.claude.com", 443, use_ssl: true, read_timeout: 10) do |http|
    http.post("/v1/oauth/revoke", body.to_json, "content-type" => "application/json")
  end
  unless response.is_a?(Net::HTTPSuccess)
    # Report the error code only, to keep the response body out of logs
    error = begin
      JSON.parse(response.body)["error"]
    rescue JSON::ParserError
      nil
    end
    raise "Revoke failed: #{response.code} #{error if error.is_a?(String)}"
  end

  puts(JSON.parse(response.body).fetch("revoked_connection_ids").to_json)
  ```

  ```rust Rust
  // cargo add reqwest --features json
  use std::{env, time::Duration};

  use anyhow::bail;
  use serde_json::{Value, json};
  use tokio::fs;

  let assertion = fs::read_to_string(env::var("CLIENT_ASSERTION_FILE")?).await?;

  let request = json!({
      "token": env::var("USER_REFRESH_TOKEN")?,
      "client_id": "clid_01ABcDeFgHiJkLmNoPqRsTuV",
      "client_assertion_type": "urn:ietf:params:oauth:client-assertion-type:jwt-bearer",
      "client_assertion": assertion.trim(),
  });
  let http = reqwest::Client::builder()
      .redirect(reqwest::redirect::Policy::none())
      .build()?;
  let response = http
      .post("https://auth.claude.com/v1/oauth/revoke")
      .json(&request)
      .timeout(Duration::from_secs(10))
      .send()
      .await?;
  let status = response.status();
  if !status.is_success() {
      // Report the error code only, to keep the response body out of logs
      let refusal: Value = response.json().await.unwrap_or_default();
      let code = refusal["error"].as_str().unwrap_or_default();
      bail!("Revoke failed: {status} {code}");
  }

  let body: Value = response.json().await?;
  println!("{}", body["revoked_connection_ids"]);
  ```
</CodeGroup>

The response lists the connection that ended:

```json
{
  "revoked_connection_ids": ["ocon_01HV9Z"]
}
```

An empty list means that the request unlinked nothing. The connection might have already ended, or the token might not meet the [sign-in revocation rules](https://platform.claude.com/docs/en/manage-claude/oauth-apps/sign-in-with-claude-scopes-tokens-and-claims#revocation). If the link might still be active, [unlink in the Console](https://platform.claude.com/docs/en/manage-claude/oauth-apps/sign-in-with-claude-connections#unlink-in-the-console) or have the user [unlink on claude.ai](https://platform.claude.com/docs/en/manage-claude/oauth-apps/sign-in-with-claude-connections#unlink-on-claude-ai).

### In the Console

To unlink a user by connection ID, follow these steps:

1. On the **User events** tab, find the user’s `sub` and copy their most recent **Connection ID**.
2. On the **Overview** tab, find the row with that ID.
3. Select **Unlink** from the row’s menu and confirm.

If you can’t find the ID, ask the user to unlink on claude.ai.

### On claude.ai

Users unlink your app in **Settings > Account** under **External apps you signed in to with Claude**.

## Handle an ended sign-in connection

When a refresh gets `invalid_grant`, treat the user as signed out and send them to sign in again with offline access. If your app keeps tokens on each device, let the user start that sign-in, because it ends their tokens on other devices. Anthropic doesn’t notify your app when a connection ends.

The user might have unlinked your app or clicked **Log out of all devices** on claude.ai. An expired or replaced refresh token gets the same error. For other refresh errors, see [Sign-in errors](https://platform.claude.com/docs/en/manage-claude/oauth-apps/sign-in-with-claude-scopes-tokens-and-claims#errors).

## Reference

<CardGroup cols={2}>
  <Card title="Sign-in scopes, tokens, and claims" icon="book" href="https://platform.claude.com/docs/en/manage-claude/oauth-apps/sign-in-with-claude-scopes-tokens-and-claims">
    Refresh rules, revocation, and sign-in errors
  </Card>

  <Card title="OAuth endpoints and parameters" icon="book" href="https://platform.claude.com/docs/en/manage-claude/oauth-apps/endpoints-and-parameters">
    Token lifetimes, client authentication, and revocation errors
  </Card>
</CardGroup>