---
title: Sign-in scopes, tokens, and claims
url: https://platform.claude.com/docs/en/manage-claude/oauth-apps/sign-in-with-claude-scopes-tokens-and-claims
description: Look up the scopes, tokens, claims, and errors for signing in with Claude.
---

<Warning>
  Signing in with Claude is a Beta Service: prerelease software provided under your agreement with Anthropic, such as the [Commercial Terms of Service](https://www.anthropic.com/legal/commercial-terms), and the [Service Specific Terms](https://www.anthropic.com/legal/service-specific-terms). Endpoints, parameters, and behavior can change during the beta. It might not be suitable for production use.
</Warning>

This page lists the values and rules that are specific to [signing in with Claude](https://platform.claude.com/docs/en/manage-claude/oauth-apps/sign-in-with-claude).

[OAuth endpoints and parameters](https://platform.claude.com/docs/en/manage-claude/oauth-apps/endpoints-and-parameters) has what sign-in shares with [Linked billing](https://platform.claude.com/docs/en/manage-claude/oauth-apps/linked-billing): endpoints, client authentication, token requests, lifetimes, redirect URI rules, and [definitions of terms](https://platform.claude.com/docs/en/manage-claude/oauth-apps/endpoints-and-parameters#terms). Where the two pages differ, follow this page for sign-in requests.

## Discovery document

The discovery document is at `https://identity.anthropic.com/users/.well-known/openid-configuration`. Fetch the signing keys from its `jwks_uri` rather than hardcoding them. If the document doesn’t list an endpoint that you need, use the [endpoint URLs](https://platform.claude.com/docs/en/manage-claude/oauth-apps/endpoints-and-parameters#endpoints) in OAuth endpoints and parameters.

The document includes these values:

| Field | Value |
| ----- | ----- |
| `issuer` | `https://identity.anthropic.com/users` |
| `authorization_endpoint` | `https://auth.claude.com/oauth/authorize` |
| `pushed_authorization_request_endpoint` | `https://auth.claude.com/v1/oauth/par` |
| `token_endpoint` | `https://auth.claude.com/v1/oauth/token` |
| `jwks_uri` | `https://identity.anthropic.com/users/jwks.json` |
| `response_types_supported` | `code` |
| `response_modes_supported` | `query` |
| `grant_types_supported` | `authorization_code`, `refresh_token` |
| `code_challenge_methods_supported` | `S256` |
| `token_endpoint_auth_methods_supported` | `private_key_jwt`, `client_secret_post`, `none` |
| `id_token_signing_alg_values_supported` | `ES256`, `RS256`. Your app uses one: see [Signing algorithm and keys](https://platform.claude.com/docs/en/manage-claude/oauth-apps/sign-in-with-claude-scopes-tokens-and-claims#signing-algorithm-and-keys). |
| `token_endpoint_auth_signing_alg_values_supported` | `ES256`, `ES384`, `ES512`, `ML-DSA-44`, `ML-DSA-65`, `ML-DSA-87`, `PS256`, `PS384`, `PS512`, `RS256`, `RS384`, `RS512` |
| `scopes_supported` | `openid`, `email`, `profile`, `offline_access` |
| `claims_supported` | The claims in [ID token claims](https://platform.claude.com/docs/en/manage-claude/oauth-apps/sign-in-with-claude-scopes-tokens-and-claims#id-token-claims) |
| `subject_types_supported` | `public`, `pairwise`. Your app always receives a [pairwise `sub`](https://platform.claude.com/docs/en/manage-claude/oauth-apps/sign-in-with-claude-scopes-tokens-and-claims#id-token-claims). |
| `authorization_response_iss_parameter_supported` | `true` |
| `request_uri_parameter_supported` | `false` |

`request_uri_parameter_supported` is `false` because `auth.claude.com` doesn’t fetch an authorization request from a URL that you host. A [pushed authorization request](https://platform.claude.com/docs/en/manage-claude/oauth-apps/sign-in-with-claude-flow#pushed-authorization-request) still works: put the `request_uri` that it returns in the authorization URL.

## Public clients

A [public client](https://platform.claude.com/docs/en/manage-claude/oauth-apps/sign-in-with-claude-setup#choose-a-client-type) sends no client assertion. Of the [client authentication](https://platform.claude.com/docs/en/manage-claude/oauth-apps/endpoints-and-parameters#client-authentication) parameters, it sends only `client_id`. It can use a standard or a pushed authorization request.

## Local redirect URIs

A desktop or CLI app of either client type can receive the callback on `localhost`, `127.0.0.1`, or `[::1]`. To accept any port, register an asterisk as the port, such as `http://localhost:*/callback`. Then, send the real port in `redirect_uri`. See [Redirect URI rules](https://platform.claude.com/docs/en/manage-claude/oauth-apps/endpoints-and-parameters#redirect-uri-rules).

## Authorization request parameters

Send the [authorization request parameters](https://platform.claude.com/docs/en/manage-claude/oauth-apps/endpoints-and-parameters#authorization-request-parameters) either in the query string of a standard authorization request or in the body of a pushed authorization request. These parameters differ for sign-in:

| Parameter | Required | Description |
| ----- | ----- | ----- |
| `scope` | Required | One or more [sign-in scopes](https://platform.claude.com/docs/en/manage-claude/oauth-apps/sign-in-with-claude-scopes-tokens-and-claims#scopes), for example, `openid email`. Include `openid` to get an ID token. |
| `nonce` | Recommended | A random value, up to 512 characters, that `auth.claude.com` returns in the ID token. If you send one, check it. |
| `request_uri` | Only after a pushed authorization request | The value that the pushed authorization request (PAR) endpoint returned |

Leave out `connection_type`, `connection_auth_target`, and `user_profile_id`: sign-in doesn’t use them.

The `prompt=login` and `max_age` parameters don’t make the person sign in to Claude again. To learn when they last signed in, read the `auth_time` claim.

## Scopes

Both client types can request these scopes. An app that you create for sign-in starts with `openid`, `email`, and `profile` turned on. For Linked billing, see the [billing scopes](https://platform.claude.com/docs/en/manage-claude/oauth-apps/endpoints-and-parameters#scopes) in OAuth endpoints and parameters.

| Scope | Description |
| ----- | ----- |
| `openid` | An ID token identifying the person who signed in |
| `email` | The person’s email address in the ID token. Needs `openid`. |
| `profile` | The person’s name in the ID token. Needs `openid`. |
| `offline_access` | Gives the app a refresh token representing the other requested scopes. Turn on **Offline access** on the app’s **Permissions** tab first. |

A request that has only these scopes and no `connection_type` doesn’t need an organization, so the approval page doesn’t ask the person to select one. All other requests, such as those for Linked billing, need one of the person’s Claude organizations. The app’s **Who can link** setting can still limit sign-in to members of your organization.

## Token response

The response to a [token request](https://platform.claude.com/docs/en/manage-claude/oauth-apps/endpoints-and-parameters#token-request-and-response) contains these fields:

| Response field | Value |
| ----- | ----- |
| `access_token` | An access token that expires after 1 hour. Sign-in doesn’t use it: the ID token carries the person’s details. |
| `token_type` | `Bearer` |
| `expires_in` | `3600` |
| `scope` | The granted scopes |
| `id_token` | The only field that identifies the person. Returned only when `scope` includes `openid`. See [ID token claims](https://platform.claude.com/docs/en/manage-claude/oauth-apps/sign-in-with-claude-scopes-tokens-and-claims#id-token-claims). |
| `refresh_token` | Returned only when the sign-in included `offline_access` |
| `refresh_token_expires_in` | Seconds until `refresh_token` expires. Absent when there is no `refresh_token`. See the [token lifetimes](https://platform.claude.com/docs/en/manage-claude/oauth-apps/endpoints-and-parameters#lifetimes). |

## Signing algorithm and keys

Your app’s ID tokens use ES256 unless you [switch your app to RS256](https://platform.claude.com/docs/en/manage-claude/oauth-apps/sign-in-with-claude-id-token-signatures#switch-to-rs256) in the Claude Console. The discovery document lists both algorithms. Accept only the one that your app is set to, except during a switch.

A refresh follows the same setting. After a switch takes effect, a refresh returns an ID token with the new algorithm, even for people who signed in earlier.

The key set at `jwks_uri` holds P-256 elliptic curve keys for ES256 and RSA keys for RS256. Each key has a `kid` and an `alg`. The ID token’s header has the `kid` and `alg` of the key that signed it. Use them to [select the key](https://platform.claude.com/docs/en/manage-claude/oauth-apps/sign-in-with-claude-id-token-signatures#verify-the-signature).

## Refresh rules

Refresh when your app needs a current ID token, for example, to check that the person’s access hasn’t ended. Send the refresh as a [token request](https://platform.claude.com/docs/en/manage-claude/oauth-apps/endpoints-and-parameters#token-request-and-response) with `grant_type` set to `refresh_token` and your `refresh_token`.

These rules replace the refresh rules in OAuth endpoints and parameters and in [Refresh the OAuth tokens](https://platform.claude.com/docs/en/manage-claude/oauth-apps/linked-billing/credential-for-each-customer#refresh-the-tokens), which cover billing connections only.

* **Each refresh replaces the token.** The `refresh_token` in the response replaces the old one, which stops working with no grace period.
* **Send one refresh at a time.** Once a response has replaced a `refresh_token`, don’t send the old one again: that might also end your newest tokens.
* **If you receive no response, a 429, or a 5xx, retry with the same `refresh_token`.** Wait at least as long as any `retry-after` header says. If the earlier request completed, you get `invalid_grant`: sign the person in again.
* **A new sign-in can end the earlier tokens.** This applies if both sign-ins have `offline_access` and only [sign-in scopes](https://platform.claude.com/docs/en/manage-claude/oauth-apps/sign-in-with-claude-scopes-tokens-and-claims#scopes). The person’s earlier refresh token stops working at the code exchange, and their earlier access token within a few minutes. That includes tokens on another device.
* **A refresh can send a narrower `scope`.** Send only scopes that the person approved. To get every approved scope that’s still on for your app, leave out `scope`. That works after a narrower refresh too.

## ID token claims

The ID token is a signed JWT. Before you use its claims, [validate the ID token](https://platform.claude.com/docs/en/manage-claude/oauth-apps/sign-in-with-claude-flow#validate-the-id-token). An [ID token from a refresh](https://platform.claude.com/docs/en/manage-claude/oauth-apps/sign-in-with-claude-scopes-tokens-and-claims#id-tokens-from-a-refresh) has fewer claims than this table lists.

| Claim | Value |
| ----- | ----- |
| `iss` | `https://identity.anthropic.com/users` |
| `sub` | A stable identifier for the person’s Claude account within your OAuth app. It is pairwise: every app, including your own other apps, receives a different `sub` for the same account. |
| `aud` | Your client ID |
| `iat`, `exp` | The issue and expiry times. The ID token expires 10 minutes after issue. |
| `nbf` | The time before which the ID token isn’t valid |
| `jti` | A unique ID for the ID token |
| `auth_time` | The time the person last authenticated to Claude |
| `nonce` | The `nonce` you sent in the authorization request. Absent if you sent none. |
| `email` | The email address on the person’s Claude account. Present only when your authorization request includes the `email` scope. |
| `email_verified` | Either `true` or absent, never `false`. At sign-in, treat an absent claim as unverified. Needs the `email` scope. See [`email_verified` claim](https://platform.claude.com/docs/en/manage-claude/oauth-apps/sign-in-with-claude-scopes-tokens-and-claims#email-verified). |
| `name` | The full name on the person’s Claude account. Present only when your authorization request includes the `profile` scope and the account has a name. |
| `amr` | How the person signed in to Claude, as an array with one value. `otp` means an emailed sign-in link, sign-in code, or organization invite link. `fed` means Google, Apple, Microsoft, or single sign-on. Absent otherwise. |

Treat `sub` as an opaque, case-sensitive string of up to 255 ASCII characters, and don’t parse it.

The `email` claim can be an Apple relay address on `privaterelay.appleid.com` or `private.icloud.com`. Messages that you send might not reach it, so ask the person for a contact address.

### `email_verified` claim

With the `email` scope, a sign-in’s ID token has `email_verified` set to `true` when the person signed in to Claude with one of these:

* **Google:** Google reports the address as verified.
* **Their organization’s single sign-on (SSO):** The address is on one of the organization’s verified domains.
* **An emailed sign-in link or code:** Anthropic sent it to the address, and the person used it to sign in.

### ID tokens from a refresh

A refresh returns an ID token when its scopes include `openid`. That token has the same `sub` but no `nonce`, `auth_time`, `email_verified`, or `amr`. Don’t check `nonce` on it.

If the refresh’s scopes include `email`, the ID token has the account’s current address. The missing `email_verified` doesn’t show whether that address is verified. At each sign-in to your app, store the address and whether the ID token includes `email_verified`. After a refresh, compare the two addresses:

* **Same address:** Treat it as you did at sign-in.
* **Different address:** Treat the new address as unverified.

## Revocation

In a [revocation request](https://platform.claude.com/docs/en/manage-claude/oauth-apps/endpoints-and-parameters#revocation), send `token`: a sign-in has no user profile, and its token response has no `connection_id`. A public client sends only `client_id` and `token`.

A sign-in that includes `offline_access` makes a [sign-in connection](https://platform.claude.com/docs/en/manage-claude/oauth-apps/sign-in-with-claude-connections) between the person and your app. To end that connection and all of its access and refresh tokens, send its newest refresh token or the access token that came with it. A token from before the person’s latest sign-in with `offline_access` doesn’t end the connection. For what happens next, see [Handle an ended sign-in connection](https://platform.claude.com/docs/en/manage-claude/oauth-apps/sign-in-with-claude-connections#handle-an-ended-connection).

A sign-in without `offline_access` makes no connection. Sending its access token ends only that token, and `revoked_connection_ids` in the response is empty.

## Errors

The [protocol errors](https://platform.claude.com/docs/en/manage-claude/oauth-apps/endpoints-and-parameters#errors) in OAuth endpoints and parameters apply to sign-in too, except those about billing. These cases differ:

| Error | When | What to do |
| ----- | ----- | ----- |
| `access_denied` on the redirect | The person declined or can’t approve this request. | Explain that the sign-in didn’t complete, and don’t assume that the person declined. Offer another way to log in. |
| An error page with no redirect | A standard authorization request has a missing or invalid parameter. | Fix the request in your code. |
| An error page with no redirect | A standard authorization request asks for a scope that isn’t allowed for your app. | Turn the scope on from the app’s **Permissions** tab, or don’t request it. |
| `invalid_scope` from the PAR or token endpoint | The requested scope isn’t allowed for your app. | Turn the scope on from the app’s **Permissions** tab, or don’t request it. |
| `invalid_scope` on a refresh | The refresh asked for a scope that the person didn’t approve. | Leave out `scope` or send only approved scopes. |
| `invalid_grant` on a refresh | The refresh token has expired or is no longer valid. | Sign the person in again. |
| `invalid_client` on a refresh | Besides a failed client assertion, **Offline access** might be off on the app’s **Permissions** tab. | If it’s off, turn **Offline access** back on. Refresh tokens that were still valid work again. |
| `unauthorized_client` on a code exchange | **Offline access** was turned off after the person approved a request with `offline_access`. | Turn **Offline access** back on. This refusal doesn’t use up the code, so send it again before it expires. |
| `unauthorized_client` on a code exchange | Any other cause. | Contact your Anthropic account team. |
| `unauthorized_client` from the revocation endpoint | A public client sent `connection_id` or `user_profile_id`. | Send `token`. |

Some people can’t approve any sign-in request. For example, a person can’t approve if they belong only to Claude Enterprise organizations and one of those organizations has verified their email domain.

## Standards

The sign-in flow and the ID token follow [OpenID Connect Core 1.0](https://openid.net/specs/openid-connect-core-1_0.html), and the discovery document follows [OpenID Connect Discovery 1.0](https://openid.net/specs/openid-connect-discovery-1_0.html). These are the known exceptions:

* ID tokens [default to ES256](https://platform.claude.com/docs/en/manage-claude/oauth-apps/sign-in-with-claude-scopes-tokens-and-claims#signing-algorithm-and-keys), but OpenID Connect’s default is RS256. See [Verify ID token signatures](https://platform.claude.com/docs/en/manage-claude/oauth-apps/sign-in-with-claude-id-token-signatures).
* Your app [can’t require a new sign-in](https://platform.claude.com/docs/en/manage-claude/oauth-apps/sign-in-with-claude-scopes-tokens-and-claims#authorization-request-parameters).

[Pushed authorization requests (RFC 9126)](https://www.rfc-editor.org/rfc/rfc9126) are optional. For the other standards, see the [list of standards](https://platform.claude.com/docs/en/manage-claude/oauth-apps/endpoints-and-parameters#standards) in OAuth endpoints and parameters.