---
title: Test and turn on sign-up from your connector
url: https://platform.claude.com/docs/en/manage-claude/oauth-apps/sign-in-from-your-connector-test
description: Test sign-up from your connector, turn it on for your users, and fix common problems.
---

<Warning>
  Signing in with Claude is a Beta Service: prerelease software provided under your agreement with Anthropic, such as the [Commercial Terms of Service](https://www.anthropic.com/legal/commercial-terms), and the [Service Specific Terms](https://www.anthropic.com/legal/service-specific-terms). Endpoints, parameters, and behavior can change during the beta. It might not be suitable for production use.
</Warning>

With [sign-up from your connector](https://platform.claude.com/docs/en/manage-claude/oauth-apps/sign-in-from-your-connector), a dialog box in Claude offers **Continue with Claude** to people who add your connector. It stays off for your listing until you ask Anthropic to turn it on. On this page, the app is the OAuth app that your live server uses, not your test app.

## Before you begin

First, [set up sign-up from your connector](https://platform.claude.com/docs/en/manage-claude/oauth-apps/sign-in-from-your-connector) and check the result on your test server.

To find the connector in the Claude Console and request its review, you need one Claude account with two roles:

* **In the Console organization:** The Admin role.
* **In the claude.ai organization that owns your listing:** A role that manages the listing. On a Team or Enterprise plan, use an Owner or Primary owner. The claude.ai Admin role can’t manage listings, and a custom role might not work.

## Test your connector

Your connector’s test page on claude.ai displays the dialog box at each click of **Connect** or **Test again**. Use it first because you can’t limit the dialog box to testers after Anthropic turns it on. Testing doesn’t start a review.

For the test itself, you need all of the following:

* A Claude account that can add connectors. If you can, use one on a Free, Pro, Max, or Ultra plan. On a Team or Enterprise plan, the test might be blocked or add the connector for the whole organization.
* No account in your product with that Claude account’s email address, so that the test creates a new account.
* A browser that isn’t logged in to your product.

If **Who can link** on the app’s **Settings** tab reads **Test users only**, do these things before you deploy:

* Add that account’s email address to the **Test users** list.
* Show the sign-in button only to your test users, for example, by checking a cookie. Otherwise, everyone who visits your login page sees a button that fails for them.
* Make sure that your login page recognizes the browser as a tester’s.

To run the test, follow these steps:

<Steps>
  <Step title="Deploy your changes">
    Deploy to the authorization server that your listing uses.
  </Step>

  <Step title="Open the test page">
    On the app’s **Settings** tab in the Console, find your connector under **Connectors**. Open the test page as the account that you chose for the test:

    * **The account that you use in the Console:** On the connector’s row, click **Test sign-in**.
    * **Another account:** Select **Copy test link** from the row’s menu, and open the link as that account.
  </Step>

  <Step title="Sign up as a new user">
    On the test page, click **Connect**. In Claude’s dialog box, click **Continue with Claude**, and then complete the connection. You should see the same pages as on your test server.
  </Step>

  <Step title="Sign back in">
    Log out of your product and return to the test page. Click **Test again**, click **Continue with Claude**, and complete the connection. You should reach the same account as before.
  </Step>

  <Step title="Sign in from your login page">
    Log out of your product again and return to the test page. Click **Test again**, and then click **Use a different login**. You should see your login page. Click your Claude sign-in button and complete the connection. You should reach the same account as before.
  </Step>

  <Step title="Clean up">
    Remove the connector from Claude, delete the account that the test created in your product, and log out.
  </Step>
</Steps>

If a step doesn’t give the result that it describes, see [Connector troubleshooting](https://platform.claude.com/docs/en/manage-claude/oauth-apps/sign-in-from-your-connector-test#troubleshooting).

## Turn on the dialog box

Anthropic reviews the connector before it turns on the dialog box. Usually, you request that review when the app is **Active**, is open to any Claude user, and has no other review open. An earlier connector request counts as an open review.

To request the review after you [test the connector](https://platform.claude.com/docs/en/manage-claude/oauth-apps/sign-in-from-your-connector-test#test-your-connector), follow these steps:

<Steps>
  <Step title="Open the app to any Claude user">
    If the app’s status is **Testing**, [publish it for review](https://platform.claude.com/docs/en/manage-claude/oauth-apps/sign-in-with-claude-setup#publish-the-app). If it’s limited to your organization, [open it to other people](https://platform.claude.com/docs/en/manage-claude/oauth-apps/sign-in-with-claude-setup#open-an-organization-app). Continue when its status is **Active** and **Who can link** reads **Any Claude user**.
  </Step>

  <Step title="Show the sign-in button to everyone">
    People who sign up through the dialog box need the button to sign in again.
  </Step>

  <Step title="Start the request">
    Switch to your organization’s [default workspace](https://platform.claude.com/docs/en/manage-claude/workspaces#how-workspaces-work) in the Console because a request from another workspace fails. On the app’s **Settings** tab, under **Connectors**, click **Submit for review**.
  </Step>

  <Step title="Select your connectors">
    In the **Submit connectors for review** dialog box, select up to 10 connectors whose servers use this app’s client ID. Then, click **Submit for review**.
  </Step>
</Steps>

Anthropic doesn’t email the result, so check the **Sign-up with Claude** column in the connector’s row:

| Status | What it means |
| ----- | ----- |
| **Test link only** | The dialog box appears only on the test page. |
| **In review** | Anthropic is reviewing the connector. |
| **Live** | The dialog box reaches your users within about 2 hours. As soon as the dialog box appears, [test from your listing](https://platform.claude.com/docs/en/manage-claude/oauth-apps/sign-in-from-your-connector-test#test-from-your-listing). |
| **Not approved** | To find out why, contact [Anthropic support](https://support.claude.com/en/articles/9015913-how-to-get-support). You can request the review again. |

An approved connector reads **Test link only** until Anthropic turns on the dialog box, so don’t submit it again. To find out whether Anthropic approved yours, contact Anthropic support.

To turn off the dialog box, contact Anthropic support. Turning it off also takes about 2 hours.

The Console might let you [submit connectors with the app’s review](https://platform.claude.com/docs/en/manage-claude/oauth-apps/sign-in-from-your-connector-test#include-connectors). Some changes and data settings [block or cancel a request](https://platform.claude.com/docs/en/manage-claude/oauth-apps/sign-in-from-your-connector-test#if-you-cant-request-a-review).

## Test from your listing

Use a Claude account on a Free, Pro, Max, or Ultra plan that has neither your connector nor an account in your product. Use a browser that isn’t logged in to your product.

Add the connector from your listing. In Claude’s dialog box, click **Continue with Claude** and complete the connection. You should see the same pages as on the test page.

If the test fails, ask Anthropic support to turn off the dialog box while you fix the cause.

To find the cause of an unexpected result, see [Connector troubleshooting](https://platform.claude.com/docs/en/manage-claude/oauth-apps/sign-in-from-your-connector-test#troubleshooting). To repeat the test as a new user, remove the connector from Claude, delete the test account in your product, and log out.

## Troubleshooting

For errors that `auth.claude.com` returns, see [Sign-in errors](https://platform.claude.com/docs/en/manage-claude/oauth-apps/sign-in-with-claude-scopes-tokens-and-claims#errors).

### No dialog box appears

First, check that Anthropic has [turned on the dialog box](https://platform.claude.com/docs/en/manage-claude/oauth-apps/sign-in-from-your-connector-test#turn-on-the-dialog-box). If it did so less than 2 hours ago, wait and try again.

Claude displays no dialog box in cases such as these. Some depend on the person’s account:

* The person already has the connector and has completed sign-in to your product. To see the dialog box again, remove the connector and add it again.
* The person is in a Claude Enterprise organization.
* The person is adding the connector for their whole Team organization. Members see the dialog box when they first connect.
* An admin manages how members sign in to your connector.

Some depend on the connector:

* Before it connects, your connector displays a form in Claude, such as a region picker, a field for a server URL, or another required field.
* The person added your server as a custom connector.
* The connector’s button reads **Reconnect** or **Re-authorize**, for example, after a failed connection.

Some depend on where the person connects:

* The person uses Claude for iOS or Claude for Android.
* The person adds a plugin (a bundle of connectors and tools) that includes your connector along with others. The dialog box can still appear later, during the plugin’s setup.

The [test page](https://platform.claude.com/docs/en/manage-claude/oauth-apps/sign-in-from-your-connector-test#test-your-connector) is an exception: it can display the dialog box for Enterprise accounts too.

### Both options in the dialog box work the same way

To find the cause, check these in order:

1. **The browser is logged in to your product:** Your server might skip to your permission screen for both options. Log out and try again.
2. **Your authorization URL has its own `idp_hint` value:** Claude doesn’t add `idp_hint=claude`. Tell Anthropic support that your URL has its own value.
3. **Your server doesn’t read the parameter:** Check the code that handles `idp_hint`.

### Your connector is missing or has no test button

Check these causes:

* Your Claude account doesn’t have [both roles](https://platform.claude.com/docs/en/manage-claude/oauth-apps/sign-in-from-your-connector-test#before-you-begin): Console Admin and a role that manages the listing.
* The listing isn’t published, isn’t **Verified**, or has more than one server address.
* The listing’s **Authentication requirement** isn’t **Always required**, or the connector displays a form in Claude before it connects.

### Claude’s approval page reads Can’t sign in to Example

<Warning>
  If Anthropic hasn’t approved the app, members who aren’t test users lose sign-in when you open it. You can keep up to 10 as test users by adding them in the same save.
</Warning>

[Open the app to other people](https://platform.claude.com/docs/en/manage-claude/oauth-apps/sign-in-with-claude-setup#open-an-organization-app). The result depends on the app’s approval:

* **Anthropic has approved the app:** Anyone can sign in after a few minutes.
* **Anthropic hasn’t approved the app:** Only test users can sign in until it does.

People outside your Claude Console organization see this message when **Who can link** is limited to your organization.

### A tester can’t sign in, and Who can link reads Test users only

Add the tester’s email address to the app’s **Test users** list. See [Add test users](https://platform.claude.com/docs/en/manage-claude/oauth-apps/sign-in-with-claude-setup#manage-test-users).

### Claude’s request is gone when the person returns

If your session cookie is `SameSite=Strict`, change it to `SameSite=Lax`. If your server resets the session at login, carry the request over to the new session.

### The browser stays on your page after a form post

If your Content Security Policy has a `form-action` directive, it can block the redirect. Add `https://auth.claude.com` and the origin of Claude’s `redirect_uri` to it.

## Special cases

### Submit connectors with the app’s review

When you publish the app, the Console’s dialog box might display **Include your connectors**. Anthropic can then turn on the dialog box in Claude as soon as it approves the app. Include connectors only if you can show the sign-in button to everyone at that point. To include them, follow these steps:

<Steps>
  <Step title="Test each connector">
    Follow [Test your connector](https://platform.claude.com/docs/en/manage-claude/oauth-apps/sign-in-from-your-connector-test#test-your-connector) for each one.
  </Step>

  <Step title="Include the connectors when you publish">
    Start to [publish the app for review](https://platform.claude.com/docs/en/manage-claude/oauth-apps/sign-in-with-claude-setup#publish-the-app). Before you submit, under **Include your connectors**, select up to 10 connectors whose servers use this app’s client ID. The Console submits them right after the app.
  </Step>

  <Step title="Show the button to everyone">
    Do this as soon as the app’s status is **Active**.
  </Step>

  <Step title="Check each connector’s status">
    See the [connector statuses](https://platform.claude.com/docs/en/manage-claude/oauth-apps/sign-in-from-your-connector-test#turn-on-the-dialog-box). Anthropic can approve the app without approving a connector.
  </Step>
</Steps>

If the app is already in review, **Submit for review** under **Connectors** on the **Settings** tab might be available. In place of step 2, use it from your default workspace to add connectors to the same review. The other steps stay the same.

### If a review request is blocked or canceled

Two cases stop or cancel a connector review request:

* **A change to the app started a review:** This cancels an open request, and its connectors return to **Test link only** or **Not approved**. Request the review again after the app’s review ends.
* **Your Console organization has a data setting such as zero data retention, HIPAA readiness, or a customer-managed encryption key:** You can’t submit connectors in the Console. Contact Anthropic support instead.